# Connect an authorization server
Source: https://claude.com/docs/claude-tag/admins/federated-access/authorization-server

Let Claude exchange a short-lived identity token for an access token from an OAuth 2.0 authorization server you run, then call your APIs with it. Covers what your token endpoint receives and must check, what it returns, and how to register it in the console.

> [!NOTE]
>
> Authorization servers are connected on the [**Federated agent access**](https://claude.ai/admin-settings/claude-tag/federated-cloud-access) page, under **Claude Tag** in the admin settings sidebar. Use its **Authorization servers** section. Connecting a server needs an organization Owner, or an admin with full Claude Tag management permission.

With an authorization server connection, Claude presents a short-lived identity token to an OAuth 2.0 authorization server you run, receives one of your access tokens in return, and calls your APIs with it. No long-lived credential for your systems is stored in Claude, and [Agent Proxy](/docs/claude-tag/concepts/agent-identity#agent-proxy) holds each access token only until it expires. The identity token names your organization and the [agent](/docs/claude-tag/concepts/agent-identity) making the request (Claude's identity in one Slack channel), and your server decides whether to issue a token for it. The identity token is based on the [Workload Authorization Grant draft specification](https://datatracker.ietf.org/doc/draft-carleton-workload-authz-grant/).

Choose this when you run an authorization server that issues tokens for your APIs. If your own service will verify the identity token on every request instead, [connect a gateway](/docs/claude-tag/admins/federated-access/connect-a-gateway). If a vendor's API gave you a private key to sign assertions with (Salesforce, for example), use the [OAuth 2.0 JWT bearer](/docs/claude-tag/admins/connections/custom#oauth-2-0-jwt-bearer) credential type instead; the console labels this page's connection **Authorization server**.

Two terms recur on this page. The **subject check** is what your server does to every identity token, confirming it belongs to your organization. The **connection check** is the probe the console runs when a gateway is connected; it doesn't run for token endpoints.

## Before you begin

* You're an organization Owner, or an admin with full Claude Tag management permission.
* Your authorization server's token endpoint is reachable from the internet over HTTPS at an address with a domain name, such as `https://auth.example.com/oauth2/token`. The console accepts an address that:
  * is at most 256 characters
  * may have a path, with no spaces or special characters in it
  * has no port number (the console drops `:443`), query, fragment, or sign-in details
  * isn't an IP address, a private-network name, an Anthropic-owned host, or a cloud token-exchange host
* The token endpoint is on a different host from the APIs Claude will call with the returned token, for example `auth.example.com` and `api.example.com`, or its address has a folder of its own, like `/oauth2` in `https://auth.example.com/oauth2/token`.
* Your server can reach `https://identity.anthropic.com` to fetch Anthropic's signing keys.
* An organization can register up to 5 [gateways](/docs/claude-tag/admins/federated-access/connect-a-gateway), and an authorization server's audience address (its **Issuer URL** value, or its token endpoint when that field is empty) counts as one.

## Copy the values from the console

In **Authorization servers**, click **Connect an authorization server**, enter your token endpoint in the **Token endpoint** field, enter your authorization server's issuer identifier in the **Issuer URL** field (or leave it empty if your server requires the token endpoint URL as the audience), and copy the **Issuer**, **JWKS URL**, **Audience**, and **Subject prefix** rows from the **Set your authorization server to accept these values** card. The card also has a **Tenant ID for tokens** row, your organization ID, which the token carries in its `tenant` claim. Then click **Cancel**; you register the endpoint after configuring the server.

| Value | What to configure |
| :- | :- |
| Issuer | `https://identity.anthropic.com/agents`, matched exactly. The OpenID Connect (OIDC) discovery document is at `https://identity.anthropic.com/agents/.well-known/openid-configuration`. |
| JWKS URL | The JSON Web Key Set (JWKS) named by `jwks_uri` in the discovery document, `https://identity.anthropic.com/agents/jwks.json`. Accept ES256 only. Select the key by `kid`, and refetch the JWKS on an unknown `kid` before rejecting the token. |
| Audience | Your authorization server's issuer identifier, as you enter it in the **Issuer URL** field when you connect the server, for example `https://auth.example.com`. It must be an HTTPS URL on the same host as the token endpoint. If your server requires the token endpoint URL as the audience instead, leave **Issuer URL** empty and the audience is the token endpoint address as the console stores it (the host lowercased, a bare trailing slash dropped, the rest kept as entered). Either way, copy the **Audience** row into your verifier rather than typing it. The `aud` claim is a JSON array with one element. Accept only this exact value, not any address on your host. |
| Subject prefix | `wimse://identity.anthropic.com/org/<your organization ID>/agent/`. Every token's `sub` claim starts with this prefix and ends with one agent's ID; see the [subject](/docs/claude-tag/admins/federated-access/token-reference#subject) format. You can [copy a channel's full subject from its **Advanced** tab](/docs/claude-tag/admins/federated-access/token-reference#find-the-subject-for-a-channel). Agent IDs change, for example when a Slack channel is deleted and recreated. |
| Tenant | Your organization ID, the value between `/org/` and `/agent/` in the **Subject prefix**, carried in every token as the `tenant` claim. |
| Expiry | Tokens expire 10 minutes after they're issued. Check `exp`, allowing up to 60 seconds of clock skew. |

## Configure the authorization server

Claude sends a standard JWT bearer grant ([RFC 7523](https://www.rfc-editor.org/rfc/rfc7523)) to the token endpoint as an HTTPS `POST` with `Content-Type: application/x-www-form-urlencoded` and `Accept: application/json`. The form body contains these fields:

```text wrap theme={null}
grant_type=urn:ietf:params:oauth:grant-type:jwt-bearer&assertion=<identity token>[&resource=<resource>][&scope=<scopes>]
```

The `resource` ([RFC 8707](https://www.rfc-editor.org/rfc/rfc8707)) and `scope` fields are present only if you set them when connecting the server. No `client_id` or `client_secret` is sent. Register one client for Anthropic's issuer that accepts this grant without client authentication; the subject check is what keeps other organizations out. The request doesn't follow redirects, and the exchange must complete within about 10 seconds.

Your server must:

* Verify the token with a standard JWT or OIDC library configured with the issuer, JWKS URL, audience, and expiry from [Copy the values from the console](#copy-the-values-from-the-console).
* Accept both `oauth-wag+jwt` and `JWT` as the token's `typ` header. Some libraries reject `oauth-wag+jwt` unless you configure them to allow it.
* Check the subject. Where your use case allows, accept only the full subjects of your own agents, and update that list when a Slack channel is deleted and recreated. A channel's agent ID can also change when it's [shared with another workspace in your Enterprise Grid](/docs/claude-tag/admins/federated-access/token-reference#subject) or stops being shared. If the ID changes, update the list. Before you add an agent to that list, check that its subject starts with your **Subject prefix**. At minimum, reject every token whose `sub` doesn't start with your **Subject prefix**, or equivalently pin `iss` and reject every token whose `tenant` isn't your organization ID. This check is required because every organization's tokens come from the same issuer; see [Authorize on the subject](/docs/claude-tag/admins/federated-access/token-reference#authorize-on-the-subject). The console's connection check doesn't run for token endpoints, so nothing tests this check for you.
* Decide what the agent may do, for example from the agent ID at the end of `sub`, and issue an access token for it. Tokens may carry additional opaque claims; ignore claims you don't recognize.
* Return `200` with a JSON body: `access_token`, `token_type` (`Bearer`, compared without regard to case, and may be omitted), and `expires_in` in seconds.

Each grant carries a fresh token with a new `jti`, so your server may reject a repeated `jti`.

Claude caches the access token when `expires_in` is between 5 minutes and 1 day, inclusive, and reuses it until about 5 minutes before it expires (for tokens shorter than 10 minutes, until half their lifetime has passed). The cache is per channel, so one channel's token is never used for another, and your server may still see more than one grant per channel within a token's lifetime. An `expires_in` outside that range, or none, makes Claude exchange a new token on every request to your APIs.

To refuse a grant, return a standard OAuth 2.0 error response, such as `400` with `{"error": "invalid_grant"}`. Any non-`2xx` status is a refusal. Claude reads only the `error` code and never shows `error_description` to anyone, so log the reason on your side. After a refusal, or any other failed exchange, the agent's request fails with an error, and Claude doesn't try the exchange again for a few seconds; your token endpoint's `Retry-After` header on a `429` or `503` response extends that wait. If one of your APIs answers `401`, or `403` with a `WWW-Authenticate: Bearer` challenge whose error is `invalid_token`, Claude drops the cached token (unless it was just issued) and exchanges a new one on the next request. A plain `403` doesn't trigger this.

## Register the endpoint and connect the server

**1. Open the Connect an authorization server dialog**

In **Authorization servers**, click **Connect an authorization server**.

**2. Enter the token endpoint**

In the **Token endpoint** field, enter the full address starting with `https://`, for example `https://auth.example.com/oauth2/token`. In the **Issuer URL** field, enter your authorization server's issuer identifier, the `iss` value it uses, for example `https://auth.example.com`. That value is the token's audience, and it must be an HTTPS URL on the same host as the token endpoint. Leave the field empty only if your server requires the token endpoint URL as the audience. Then the **Token endpoint** address is the audience. The **Audience** row of the card shows which one will be sent.

**3. Confirm the subject check and register**

Select the checkbox labeled **This authorization server checks that each token's subject belongs to your organization**. The **Register server** button stays disabled until you do. The checkbox is your confirmation that the server makes the subject check described under [Configure the authorization server](#configure-the-authorization-server), and a server that doesn't must not be connected. Then click **Register server**. The dialog notes that the automatic connection check doesn't run for token endpoints. The token's audience, your **Issuer URL** value or the token endpoint if you left that field empty, is registered as a gateway with the check marked **Skipped**, and the dialog moves to the second step.

If you close the dialog at that point, the audience address stays registered and counts toward the limit. To continue later, click **Connect an authorization server** again, enter the same **Token endpoint** and **Issuer URL**, and select the checkbox again, which returns you to the second step. Don't use **Add to bundle** on that address's row in the **Gateways** table; that would connect the address as a gateway, after which the server can't be connected.

**4. Choose the APIs and the bundle**

Optionally enter a **Resource**, the API the returned token should be scoped to as an absolute URI (for example `https://api.example.com`), and a **Scope**, space-separated scopes to request. In **Allowed API hosts**, add the hosts Claude may call with the returned token, for example `api.example.com`. A wildcard as the leftmost label matches any subdomain. An entry or wildcard can cover the token endpoint's host only when the endpoint's address has a folder of its own, like `/oauth2` in `https://auth.example.com/oauth2/token`. In that case, list the paths Claude may use, such as `/graphql`, under **Allowed API paths**. A listed path covers everything under it, and a path that overlaps the token endpoint's folder isn't allowed. List each path without a wildcard, because `*` matches only a literal `*`. Then choose a bundle from the **Access bundle** list (or create one: click **New bundle** if the dialog shows it, enter a **Bundle name**, and click **Create bundle**) and click **Connect server**.

This creates a [connection](/docs/claude-tag/admins/add-connections) in that bundle, with the API hosts under **Allowed hosts**. Agent Proxy attaches the access token as an `Authorization: Bearer` header to Claude's requests to those hosts. A token endpoint can be connected once in your organization, in one bundle, and the connection applies wherever that bundle applies.

To limit the connection to certain paths later, set **Path prefixes** in its **Edit connection** dialog, as [Restrict by path or method](/docs/claude-tag/admins/add-connections#restrict-by-path-or-method) describes. If you listed **Allowed API paths**, these prefixes can't allow a path outside them, and `*` matches only a literal `*` there too.

The **Authorization servers** table lists each server by its **Token endpoint**, with its audience if you entered an **Issuer URL**, its **Access bundle**, its **Allowed hosts**, when it was **Added**, and a **Remove** action. The audience address also appears in the **Gateways** table with its check marked **Skipped** and a note that a connected authorization server uses it.

## Let agents use the APIs

Claude uses the connection in the channels where its bundle applies, within the [limits for channels with guests and Slack Connect channels](/docs/claude-tag/admins/federated-access/limits#channels-with-guests-and-slack-connect-channels). A bundle you created in the connect dialog applies nowhere until you choose places; see [Manage federated connections on the Connectors tab](/docs/claude-tag/admins/federated-access/overview#manage-federated-connections-on-the-connectors-tab).

Claude also needs to know what the APIs are for. Add a line like this to the scope's [custom instructions](/docs/claude-tag/admins/attach-to-scope#add-custom-instructions):

```text wrap theme={null}
The internal orders API is at https://api.example.com; see GET /openapi.json for what it offers. Authentication is already set up.
```

The exchange happens in Agent Proxy, outside Claude's sandbox, so Claude can't perform it itself.

New threads pick up the connection on their own. In a thread already running, ask Claude to use the API and name its host. If Claude still can't, send [`@Claude !restart`](/docs/claude-tag/users/commands#restart-a-stuck-or-wrong-context-session) in that thread. Claude then continues from a fresh session with your organization's current configuration.

## Verify the connection

[Federated connections](/docs/claude-tag/admins/federated-access/limits#where-federated-connections-work) work only in agent sessions, such as a Slack channel. A test from a personal session, such as a direct message with `@Claude`, won't work.

In a channel where the connection applies, start a new thread and ask Claude to make a small read:

```text wrap theme={null}
@Claude call GET /openapi.json on https://api.example.com and tell me what the API offers.
```

Then check your authorization server's logs for a JWT bearer grant whose token has your **Subject prefix**, and your API's logs for a request carrying the access token it issued. If the grant was refused, your server's own error is the reason; Claude sees only that the request failed. See [Troubleshoot federated agent access](/docs/claude-tag/admins/federated-access/troubleshooting) for the errors Claude shows.

## Remove the server

Before you remove a server you plan to connect again, collect its values and check its bundle as [Change the allowed API paths or scope](#change-the-allowed-api-paths-or-scope) describes. The console doesn't show some of the values, and the **Access bundle** list may not offer the server's bundle.

In the **Authorization servers** table, click **Remove** in the server's row, then **Remove server** in the confirmation. Claude stops using the connection within about a minute, in existing threads as well as new ones, and the connection is removed from its bundle. An access token your server already issued stays valid with your server until it expires, and Agent Proxy discards it with the connection. The audience address stays registered as a gateway, so to free its place in the limit, also click **Remove** in that address's row of the **Gateways** table. To change the address, do both removals, then connect the server again with the new address.

### Change the allowed API paths or scope

To change the **Resource**, **Scope**, or **Allowed API paths** of a connected server, remove the server and connect it again. The new connection has no **Methods** or **Path prefixes** limits until you set them again.

If you entered `/*` as a path, first look under **Path prefixes** in the connection's [**Edit connection** dialog](/docs/claude-tag/admins/federated-access/overview#manage-federated-connections-on-the-connectors-tab). If it's there, delete it and save. **Allowed API paths** can hold a `/*` too, and the console doesn't show that list. To change it, follow the numbered steps in this section, which collect the server's values before you remove it.

The **Access bundle** list doesn't offer every bundle. For example, it leaves out the **Organization** bundle and the bundles Claude Tag makes for one channel, workspace, or connector. A server in such a bundle has to go into another bundle when you connect it again. That changes the [`profile_id`](/docs/claude-tag/admins/federated-access/token-reference#claims) in its tokens and can change where the connection applies.

1. Collect the values to enter again:
   * **From your own records**: the **Resource**, **Scope**, and **Allowed API paths**, which the console doesn't show
   * **From the server's row in the Authorization servers table**: the token endpoint, access bundle, allowed hosts, and the audience if the row shows one
   * **From the connection's Edit connection dialog**, which you open as [Manage federated connections on the Connectors tab](/docs/claude-tag/admins/federated-access/overview#manage-federated-connections-on-the-connectors-tab) describes: any **Methods** and **Path prefixes** limits
   * **From the connection's row in the connector's Access from table**, described under [Manage federated connections on the Connectors tab](/docs/claude-tag/admins/federated-access/overview#manage-federated-connections-on-the-connectors-tab): where the connection applies
2. Check whether you can choose the server's bundle again. On the **Federated agent access** page, click **Connect an AWS role** in **Cloud roles**, because that dialog offers the same bundles. Look for the server's bundle in the **Access bundle** list, then click **Cancel**. If the bundle isn't listed, or the dialog shows no list, the server has to go into another bundle.
3. In the server's row, click **Remove**, then **Remove server** in the confirmation.
4. [Connect the server again](#register-the-endpoint-and-connect-the-server) with the same **Token endpoint**. In the **Issuer URL** field, enter the audience you copied, or leave the field empty if the row showed none. Enter the other values you collected, with any changes. Then choose the bundle and click **Connect server**:
   * **If the Access bundle list offers the server's bundle**: choose that bundle, which keeps the `profile_id` the same. Once you click **Connect server**, Claude can use the connection in that bundle's places without **Methods** or **Path prefixes** limits, so do step 5 right away.
   * **If the list doesn't offer it, or the dialog shows no list**: create a bundle for this server alone. In an existing bundle, the connection would reach the places where that bundle already applies, and any place you add would get everything else in the bundle.
5. In the new connection's **Edit connection** dialog, set any limits you noted. If you set **Path prefixes**, make sure they also cover each path you added to **Allowed API paths**.
6. If you created a bundle, [choose where it applies](/docs/claude-tag/admins/federated-access/overview#manage-federated-connections-on-the-connectors-tab), adding only the places you noted in step 1.

## Common errors

Five messages come up while connecting:

* **"The issuer URL must be an https URL on the same host as the token endpoint. Leave it empty to use the token endpoint as the audience."**: the **Issuer URL** value is not an HTTPS URL on the token endpoint's host. Enter the issuer identifier your server uses there, or clear the field.
* **"This token endpoint is already connected in the bundle"**: the server already has its one connection. Apply that bundle where you need the server instead; see [Manage federated connections on the Connectors tab](/docs/claude-tag/admins/federated-access/overview#manage-federated-connections-on-the-connectors-tab).
* **"This organization has reached its limit of 5 registered gateways, which includes token endpoints"**: remove an unused row from the **Gateways** table first.
* **"The allowed hosts can't include the token endpoint's host"**: an **Allowed API hosts** entry, or a wildcard in it, covers the token endpoint's host, and the endpoint's address has no folder of its own. Put the token endpoint on a different host from the APIs, or use a token endpoint address with a folder of its own, like `/oauth2` in `https://auth.example.com/oauth2/token`.
* **"That address is already connected as a gateway. Enter your authorization server's own addresses, or remove the gateway first."**: the token endpoint, or the **Issuer URL** value, is the address of a gateway connected in one of your bundles. Enter the server's own addresses, or delete that gateway's connection from its bundle first, as [Manage federated connections on the Connectors tab](/docs/claude-tag/admins/federated-access/overview#manage-federated-connections-on-the-connectors-tab) describes.

For other dialog messages, see [Troubleshoot federated agent access](/docs/claude-tag/admins/federated-access/troubleshooting).

If Claude reports HTTP 403 with a reason that starts with [`request blocked: federated connections work only in agent sessions`](/docs/claude-tag/admins/federated-access/troubleshooting#request-blocked-federated-connections-work-only-in-agent-sessions), the request came from a personal session, such as a direct message with `@Claude`. A personal session runs under a person's own account. [Federated connections](/docs/claude-tag/admins/federated-access/limits#where-federated-connections-work) work only in agent sessions, so test again from a new thread in a Slack channel where the connection [applies](/docs/claude-tag/admins/attach-to-scope#how-scopes-inherit).

## Related resources

* [Give Claude access](/docs/claude-tag/admins/add-connections): the bundle and connection model
* [Attach a bundle to a scope](/docs/claude-tag/admins/attach-to-scope): where a connection applies
* [Identity token reference](/docs/claude-tag/admins/federated-access/token-reference): every claim in the token, lifetimes, and key rotation
* [Connect a gateway](/docs/claude-tag/admins/federated-access/connect-a-gateway): the alternative where your own service verifies the token on every request
* [Troubleshoot federated agent access](/docs/claude-tag/admins/federated-access/troubleshooting): console and runtime errors for every connection type