# Connect an AWS role
Source: https://claude.com/docs/claude-tag/admins/federated-access/aws

Let Claude sign in to an IAM role in your AWS account with a short-lived identity token instead of stored access keys. Covers the identity provider and trust policy to create in AWS, how to connect the role in the console, and how to verify the connection in CloudTrail.

> [!NOTE]
>
> AWS roles are connected on the [**Federated agent access**](https://claude.ai/admin-settings/claude-tag/federated-cloud-access) page, under **Claude Tag** in the admin settings sidebar. Use its **Cloud roles** section. Connecting a role needs an organization Owner, or an admin with full Claude Tag management permission.

With an AWS role connection, Claude signs in to an IAM role in your AWS account with a short-lived identity token and calls AWS with the role's permissions. No access key is stored in Claude. The token names your organization and the [agent](/docs/claude-tag/concepts/agent-identity) making the request (Claude's identity in one Slack channel), and your role's trust policy decides which tokens to accept. If someone else manages your AWS account, give them the values from the console and the trust policy below; the console steps need an organization Owner or a [Claude Tag admin](/docs/claude-tag/admins/restrict-access#delegate-claude-tag-administration).

## Before you begin

* You're an organization Owner, or an admin with full Claude Tag management permission.
* You can create an IAM identity provider and an IAM role in an AWS account in the standard AWS partition. Roles in AWS GovCloud (US) and AWS China can't be connected.
* You know which AWS service hosts Claude will call, for example `s3.us-west-2.amazonaws.com` and `*.s3.us-west-2.amazonaws.com` for S3 in one region.

## Copy the values from the console

In **Cloud roles**, click **Connect an AWS role** and copy the **Issuer**, **Audience**, and **Subject prefix** rows from the **Set the role's trust policy to accept these values** card. The card also has a **Tenant ID for tokens** row with your organization ID, and a **StringLike sub** row with your **Subject prefix** plus `*`, the value the trust policy's `StringLike` condition takes. Then click **Cancel**; you connect the role after creating it in AWS.

| Value | What it is |
| :- | :- |
| Issuer | `https://identity.anthropic.com/agents`. The URL of the identity provider you create in AWS, including the `/agents` path. |
| Audience | `sts.amazonaws.com`. The same for every organization, so it can't identify yours. |
| Subject prefix | `wimse://identity.anthropic.com/org/<your organization ID>/agent/`. Every token's subject starts with this prefix and ends with one agent's ID. The trust policy must require at least this prefix. |

## Create the identity provider and role in AWS

**1. Create the IAM identity provider**

In the AWS account that owns the role, create an IAM OpenID Connect (OIDC) identity provider with the provider URL `https://identity.anthropic.com/agents` and the audience `sts.amazonaws.com`. Include the `/agents` path. A provider created with the bare hostname, or with any other path, makes every sign-in fail later with an invalid-token or provider error from AWS. You don't need to supply a certificate thumbprint, because AWS verifies the provider's certificate itself.

To confirm the provider, run `aws iam get-open-id-connect-provider --open-id-connect-provider-arn <provider ARN>` and check that `Url` is `identity.anthropic.com/agents` (AWS stores the URL without `https://`) and `ClientIDList` contains `sts.amazonaws.com`.

**2. Create the role with this trust policy**

Create an IAM role with the trust policy below. Replace the account ID with yours (the rest of the provider ARN is the same for every account), and replace the `sub` value with your **Subject prefix** followed by `*`.

```json theme={null}
{
  "Version": "2012-10-17",
  "Statement": [
    {
      "Effect": "Allow",
      "Principal": {
        "Federated": "arn:aws:iam::123456789012:oidc-provider/identity.anthropic.com/agents"
      },
      "Action": "sts:AssumeRoleWithWebIdentity",
      "Condition": {
        "StringEquals": {
          "identity.anthropic.com/agents:aud": "sts.amazonaws.com"
        },
        "StringLike": {
          "identity.anthropic.com/agents:sub": "wimse://identity.anthropic.com/org/org_01Hx7rQkPzT9sN3mVbJw2eYd/agent/*"
        }
      }
    }
  ]
}
```

Keep both conditions. Because every organization's tokens come from the same issuer with the same audience, the `sub` condition is the only thing that limits the role to your organization; see [Authorize on the subject](/docs/claude-tag/admins/federated-access/token-reference#authorize-on-the-subject). The wildcard replaces only the agent ID at the end. Never put a wildcard before `/agent/`. `StringEquals` on the prefix never matches, so keep the prefix condition under `StringLike`. Both condition keys start with `identity.anthropic.com/agents:` (the issuer without `https://`).

The prefix condition is the minimum, and it admits every agent in your organization. Where your use case allows, pin the role to specific agents instead, which is the strongest form: use `StringEquals` on `identity.anthropic.com/agents:sub` with one full subject, or a JSON array of full subjects. [Copy a channel's subject from its **Advanced** tab](/docs/claude-tag/admins/federated-access/token-reference#find-the-subject-for-a-channel). If the tab doesn't show one, learn it from CloudTrail after a first sign-in under the prefix condition. Before you add a subject to the policy, check that it starts with your **Subject prefix**. Agent IDs change when a Slack channel is deleted and recreated, so update the policy when that happens. A channel's agent ID can also change when it's [shared with another workspace in your Enterprise Grid](/docs/claude-tag/admins/federated-access/token-reference#subject) or stops being shared. If the ID changes, update the policy.

A policy that lists exact subjects [refuses each new agent](/docs/claude-tag/admins/federated-access/troubleshooting#a-connection-works-in-one-channel-but-not-in-a-new-one) until you add its subject. A new channel gets its own agent, except in cases such as a public channel shared across workspaces in your Enterprise Grid. Each group DM also gets its own agent, and so does each [direct message from a member without a Claude account](/docs/claude-tag/admins/restrict-access#direct-messages-from-members-without-a-claude-account).

After a public channel is shared inside your Enterprise Grid, [other sessions can use its agent ID](/docs/claude-tag/admins/federated-access/token-reference#subject), such as sessions in other public channels shared the same way. A rule pinned to that agent's subject accepts tokens from all of them.

**3. Attach permissions**

Attach a least-privilege permissions policy to the role for the work Claude will do. The check under [Verify the connection](#verify-the-connection) needs no permissions. Each sign-in gives Claude temporary credentials that last 1 hour, the AWS default. Claude doesn't ask for a different length, and the role's maximum session duration setting doesn't change this.

To cut off access before the credentials expire, follow these steps in order:

1. Stop new sign-ins. Either change the role's trust policy so that it doesn't accept Claude's tokens, or remove the connection. To remove the connection, click **Remove** in the role's row of the **Cloud roles** table, then **Remove role**.
2. Wait about a minute for either change to take effect. Then, in IAM, use the role's **Revoke active sessions** option. If you revoke the sessions without stopping new sign-ins, Claude signs in again and gets new credentials.
3. Allow a few minutes for CloudTrail to record new events. Then look in the US East (N. Virginia) region or a multi-region trail for an `AssumeRoleWithWebIdentity` event on the role that succeeded after you revoked the sessions. If you find one, check that step 1 stopped new sign-ins, then revoke the sessions again.
4. If the role can assume other roles and the connection allowed an STS host, including through `*.amazonaws.com`, revoke those roles' sessions too. Revoking a role's sessions affects everyone who uses that role.

## Connect the role in the console

**1. Open the Connect an AWS role dialog**

In **Cloud roles**, click **Connect an AWS role**.

**2. Enter the role ARN**

In the **Role ARN** field, enter the role's ARN, for example `arn:aws:iam::123456789012:role/ClaudeTag`. The role's name is used as the connection's name.

**3. Add the allowed AWS hosts**

In the **Allowed AWS hosts** field, enter the hosts Claude needs, plus `sts.amazonaws.com` for the [first verification](#verify-the-connection). AWS hosts serve every AWS account, so read [Shared cloud hosts](/docs/claude-tag/admins/federated-access/limits#shared-cloud-hosts) before you choose them. You can change the list later from the connection's [**Edit connection** dialog](/docs/claude-tag/admins/add-connections#set-allowed-websites), which you open from the connection's row on the **Claude's connectors** tab; see [Manage federated connections on the Connectors tab](/docs/claude-tag/admins/federated-access/overview#manage-federated-connections-on-the-connectors-tab). A wildcard covers subdomains only: `*.s3.us-west-2.amazonaws.com` matches `example-reports.s3.us-west-2.amazonaws.com` but not `s3.us-west-2.amazonaws.com`. The AWS CLI and SDKs use both forms for S3, so list both the plain host and the wildcard for each region, and for `us-east-1` also `*.s3.amazonaws.com`, the older global S3 address some tools still use there. Every host must end in `.amazonaws.com`. The sign-in itself goes to the AWS Security Token Service (STS) from Anthropic's side and doesn't need an entry here.

**4. Confirm the trust policy**

Select the checkbox labeled **The role's trust policy requires the subject prefix shown above**. The **Connect role** button stays disabled until you do. Select it only if the trust policy pins `sub` to one or more full subjects under your **Subject prefix**, or to your prefix followed by `*` under `StringLike`, as described under [Create the identity provider and role in AWS](#create-the-identity-provider-and-role-in-aws).

**5. Choose a bundle and connect**

Choose a bundle from the **Access bundle** list, or create one: click **New bundle** if the dialog shows it, enter a **Bundle name**, and click **Create bundle**. Then click **Connect role**. This creates a [connection](/docs/claude-tag/admins/add-connections) in that bundle, with the hosts you entered under **Allowed hosts**. A role can be connected in one bundle only, and it applies wherever that bundle applies.

The **Cloud roles** table has **Role**, **Access bundle**, **Allowed hosts**, **Added**, and **Actions** columns. Each connection's name appears under **Role** with the role's ARN and an **AWS role** chip beneath it, and **Check trust policy** and **Remove** are under **Actions**.

## Let agents use the role

Claude uses the role in the channels where its bundle applies, within the [limits for channels with guests and Slack Connect channels](/docs/claude-tag/admins/federated-access/limits#channels-with-guests-and-slack-connect-channels). A bundle you created in the connect dialog applies nowhere until you choose places; see [Manage federated connections on the Connectors tab](/docs/claude-tag/admins/federated-access/overview#manage-federated-connections-on-the-connectors-tab).

Claude also needs to know what the role is for. Add a line like this to the scope's [custom instructions](/docs/claude-tag/admins/attach-to-scope#add-custom-instructions):

```text wrap theme={null}
Use the AWS CLI to read the S3 bucket example-reports in us-west-2. AWS access is already set up.
```

Claude calls AWS with `curl`, an AWS SDK, or the AWS CLI, as with an [AWS SigV4 credential](/docs/claude-tag/admins/connections/custom#aws-sigv4). [Agent Proxy](/docs/claude-tag/concepts/agent-identity#agent-proxy) signs each request at the network boundary with the role's temporary credentials, so the sandbox never holds them. Some tools, such as Docker with Amazon ECR, [don't work through the connection](/docs/claude-tag/admins/federated-access/limits#aws-requests-and-tools).

New threads pick up the connection on their own. In a thread already running, ask Claude to use AWS. If Claude still can't, send [`@Claude !restart`](/docs/claude-tag/users/commands#restart-a-stuck-or-wrong-context-session) in that thread. Claude then continues from a fresh session with your organization's current configuration.

## Verify the connection

[Federated connections](/docs/claude-tag/admins/federated-access/limits#where-federated-connections-work) work only in agent sessions, such as a Slack channel. A test from a personal session, such as a direct message with `@Claude`, won't work.

In a channel where the role's connection applies, start a new thread and ask Claude to run a connectivity check. The check is Claude's own request to `sts.amazonaws.com`, so that host must be under the connection's **Allowed hosts** for this check. The sign-in itself needs no entry there. After the check passes, remove `sts.amazonaws.com` again. While it is listed, Claude can send any STS request signed with the role's credentials. If the role is allowed to assume another role, the credentials AWS returns are readable in Claude's sandbox. The call needs no permissions policy on the role. Send Claude this prompt:

```text wrap theme={null}
@Claude Connectivity check for this channel's AWS connection. Please run exactly:

curl -sS -o /tmp/resp.txt -w '%{http_code}' 'https://sts.amazonaws.com/?Action=GetCallerIdentity&Version=2011-06-15'

and tell me the HTTP status code it prints and, only if it is not 200, the first 200 characters of /tmp/resp.txt.
```

A status of 200 means the sign-in worked. Then check CloudTrail in the AWS account for an `AssumeRoleWithWebIdentity` event on your role whose identity provider names `identity.anthropic.com/agents`. Look in the US East (N. Virginia) region or in a multi-region trail, and allow a few minutes for the event to appear. Claude signs in at that region's STS endpoint, `sts.us-east-1.amazonaws.com`. If that endpoint refuses the sign-in or doesn't respond, Claude can try again at the global endpoint, `sts.amazonaws.com`, so one sign-in can appear as two events.

The role session name is an opaque ID for the Claude session that signed in. Claude may reuse one sign-in's credentials for most of the hour across threads in the same channel, so not every request produces a sign-in event. If AWS keeps answering requests with 403, Claude signs in again within about five minutes.

If Claude reports that the request was refused, CloudTrail usually shows why.

* No sign-in event at all means Claude didn't sign in to AWS. Check that the host is in the connection's **Allowed hosts**, and that [no allowed domain takes priority](/docs/claude-tag/admins/federated-access/troubleshooting#requests-from-claude-arrive-with-no-token).
* An invalid-token or provider error on the sign-in usually means the identity provider's URL doesn't exactly match the issuer, `https://identity.anthropic.com/agents`.
* `AccessDenied` on the sign-in means the trust policy didn't accept the token. Check the `sub` condition and the condition-key prefix.
* A denied action after a successful sign-in means AWS denied the action. Check the role's permissions policy first, then any bucket policy, permissions boundary, or service control policy.

See [Troubleshoot federated agent access](/docs/claude-tag/admins/federated-access/troubleshooting) for the errors Claude shows.

To disconnect a role, click **Remove** in the role's row of the **Cloud roles** table, then **Remove role** in the confirmation. Claude stops using the role within about a minute, in existing threads as well as new ones, and the connection is removed from its bundle. Credentials from an earlier sign-in stay valid in AWS until they expire, within 1 hour.

## Common errors

Two messages come up while connecting:

* **"This role is already connected in the bundle"**: the role already has its one connection. Apply that bundle where you need the role instead; see [Manage federated connections on the Connectors tab](/docs/claude-tag/admins/federated-access/overview#manage-federated-connections-on-the-connectors-tab).
* **"Enter a role ARN like `arn:aws:iam::123456789012:role/ClaudeTag`"**: the **Role ARN** field rejected the value, most often because the ARN is in the AWS GovCloud (US) or AWS China partition, which can't be connected.

For other dialog messages, see [Troubleshoot federated agent access](/docs/claude-tag/admins/federated-access/troubleshooting).

If Claude reports HTTP 403 with a reason that starts with [`request blocked: federated connections work only in agent sessions`](/docs/claude-tag/admins/federated-access/troubleshooting#request-blocked-federated-connections-work-only-in-agent-sessions), the request came from a personal session, such as a direct message with `@Claude`. A personal session runs under a person's own account. [Federated connections](/docs/claude-tag/admins/federated-access/limits#where-federated-connections-work) work only in agent sessions, so test again from a new thread in a Slack channel where the connection [applies](/docs/claude-tag/admins/attach-to-scope#how-scopes-inherit).

## Related resources

* [Give Claude access](/docs/claude-tag/admins/add-connections): the bundle and connection model
* [Attach a bundle to a scope](/docs/claude-tag/admins/attach-to-scope): where a role connection applies
* [Identity token reference](/docs/claude-tag/admins/federated-access/token-reference): every claim in the token, lifetimes, and key rotation
* [Troubleshoot federated agent access](/docs/claude-tag/admins/federated-access/troubleshooting): console and runtime errors for every connection type
* [AWS SigV4 credential](/docs/claude-tag/admins/connections/custom#aws-sigv4): the stored-key alternative, and how Claude signs AWS requests