# Connect a gateway
Source: https://claude.com/docs/claude-tag/admins/federated-access/connect-a-gateway

Connect a gateway you run so Claude Tag can call your internal services with a short-lived identity token instead of a stored credential. Covers what the gateway must check, how to register it in the console, and how to verify the connection.

> [!NOTE]
>
> Gateways are connected on the [**Federated agent access**](https://claude.ai/admin-settings/claude-tag/federated-cloud-access) page, under **Claude Tag** in the admin settings sidebar. Use its **Gateways** section. Connecting a gateway needs an organization Owner, or an admin with full Claude Tag management permission.

A gateway is a service you run between Claude and your internal systems. Every request Claude sends it carries a signed identity token naming your organization and the [agent](/docs/claude-tag/concepts/agent-identity) making the request (Claude's identity in one Slack channel). The gateway checks the token, decides what that agent may do, and forwards the request with your own credentials. No long-lived credential for your systems is stored in Claude.

Two terms recur on this page. The **subject check** is what your gateway does to every token, confirming it belongs to your organization. The **connection check** is what the console does once, when you connect the gateway, confirming that your gateway performs the subject check.

## Before you begin

* You're an organization Owner, or an admin with full Claude Tag management permission.
* The gateway has a public HTTPS address with a domain name, such as `https://gateway.example.com`, on the standard HTTPS port. The console rejects a path, port, trailing slash, IP address, private-network name, Anthropic-owned host, or cloud token-exchange host.
* The gateway can reach `https://identity.anthropic.com` to fetch Anthropic's signing keys.
* If you start from Anthropic's [sample gateway](https://github.com/anthropics/claude-tag-wif-gateway-sample) (Python, Apache 2.0), terminate TLS in front of it, because it listens on plain HTTP, and set its `audience` to the public address you register.
* An organization can register up to 5 addresses, counting gateways and authorization-server audience addresses together.

## Copy the values and deploy the gateway

In **Gateways**, click **Connect a gateway** and copy the **Issuer**, **JWKS URL**, **Subject prefix**, and **Control subject** rows from the **Set your gateway to accept these values** card, which appears as soon as the dialog opens and doesn't depend on the address. The card also has a **Tenant ID for tokens** row, your organization ID, which the token carries in its `tenant` claim. Then click **Cancel**; you register the gateway after deploying it.

Claude authenticates with a JSON Web Token (JWT) in the `Authorization: Bearer` header of every request. It reuses a token for a session's requests for about five minutes, or until your gateway answers 401 to it, so don't treat a repeated `jti` as a replay. A busy session can use many tokens at the same time. Verify it with a standard JWT or OpenID Connect (OIDC) library configured with these values.

| Value | What to configure |
| :- | :- |
| Issuer | `https://identity.anthropic.com/agents`, matched exactly. The OIDC discovery document is at `https://identity.anthropic.com/agents/.well-known/openid-configuration`. |
| Signing keys | The JSON Web Key Set (JWKS) named by `jwks_uri` in the discovery document, `https://identity.anthropic.com/agents/jwks.json`. Accept ES256 only. On an unknown key ID, refetch the key set before rejecting the token. |
| Audience | Your gateway address as the console stores it (the console converts the host to lowercase), for example `https://gateway.example.com`. The `aud` claim is a JSON array with one element, so use the library's audience option. |
| Subject prefix | `wimse://identity.anthropic.com/org/<your organization ID>/agent/`, copied from the dialog. Every token's `sub` claim names one agent in one organization. |
| Tenant | Your organization ID, the value between `/org/` and `/agent/` in the **Subject prefix**, carried in every token as the `tenant` claim. |
| Control subject | A reserved test identity in your organization, copied from the dialog. Anthropic uses it only for the connection check. |
| Expiry | Tokens expire 10 minutes after they're issued. Check `exp`, allowing up to 60 seconds of clock skew. |

The subject check is yours to implement, and it's required, because every organization's tokens come from the same issuer; see [Authorize on the subject](/docs/claude-tag/admins/federated-access/token-reference#authorize-on-the-subject). Implement the check in one of two forms, strongest first:

* Accept only an explicit list of your own agents' full subjects, when your use case allows it. The sample gateway does this by default and offers the prefix form below as an opt-in setting. You can [copy a channel's subject from its **Advanced** tab](/docs/claude-tag/admins/federated-access/token-reference#find-the-subject-for-a-channel). Agent IDs change when a Slack channel is deleted and recreated, so you update the list when that happens. A channel's agent ID can also change when it's [shared with another workspace in your Enterprise Grid](/docs/claude-tag/admins/federated-access/token-reference#subject) or stops being shared. If the ID changes, you update the list.
* Otherwise, reject every token whose `sub` doesn't start with your **Subject prefix**, or pin `iss` and `tenant` together. The `tenant` claim is your organization ID, the same value the subject carries between `/org/` and `/agent/`, so checking it is the subject check in claim form. This is the minimum.

For the connection check, the gateway also needs a route at the address itself, with no path, that answers an empty `POST` by verifying the token and reporting whether the subject is accepted (2xx if it is, 401 or 403 if not) and does nothing else. Agents normally call a path; the root route exists for the connection check, and an agent that calls it gets the same accept-or-reject answer. The sample gateway calls this its readiness route. The check sends it two requests, and any other status from either one fails the check:

* A token valid in every other way (your audience, Anthropic's issuer and signature, unexpired) whose subject isn't your organization. The gateway must answer 401 or 403. Only the `tenant` or subject check can reject it.
* A token for the **Control subject**. The gateway must answer 2xx. A gateway that lists exact subjects must include the control subject in its list, and a prefix or `tenant` check accepts it on its own, because it belongs to your organization. Either way, map it to no service.

With the sample gateway, set `audience` in `config.yaml` to your registered address and add a `principals` entry for the **Control subject** with `allowed_services: []` (the example config has a placeholder organization ID).

By default the sample accepts only the subjects listed under `principals`; an agent that isn't listed gets 403, and the sample logs its full subject. Before you add a logged subject to `principals`, check that it starts with your **Subject prefix**. Don't add a subject that fails this check, and remove any listed subject that fails it. To accept every agent in your organization instead, add an `organization_principals` entry keyed by your **Subject prefix**. The control subject still needs its exact `principals` entry either way.

Never forward the Claude Tag token downstream; replace the `Authorization` header with your own credential. Treat the request's path as untrusted, and add your credential only after checking that the exact address you're about to call still points at your own service, and that the service will read it as a route the agent may use.

## Register the gateway in the console

**1. Open the Connect a gateway dialog**

In **Gateways**, click **Connect a gateway**.

**2. Enter the gateway address**

In the **Gateway address** field, enter the host only, in lowercase, starting with `https://`, for example `https://gateway.example.com`. This address is the token's audience.

**3. Confirm the subject check**

Select the **This gateway checks that each token's subject belongs to your organization** checkbox. The **Run check and connect** button stays disabled until you do. Select it only if the gateway rejects every subject outside your organization, by explicit list, by prefix, or by the `tenant` claim.

**4. Run the connection check**

Leave the **Run the check** option selected and click **Run check and connect**. The check can take up to a minute. If it fails, nothing is registered; see [Common errors](#common-errors). If the gateway can't be reached from the internet yet, select the **Skip the check** option, enter a **Reason for skipping**, and click **Connect without the check**. The reason is shown in the **Gateways** table, under the **Skipped** result's **Details**. Entering an address that is already registered runs the check again (unless you skip it) without changing the stored result, then moves to the bundle step.

**5. Add the gateway to a bundle**

Choose a bundle from the **Access bundle** list, or create one: click **New bundle** if the dialog shows it, enter a **Bundle name**, and click **Create bundle**. Then click **Add to bundle**. This creates a connection in that bundle, with the gateway's host as its allowed website. A gateway can be in more than one bundle, and it applies wherever those bundles apply. The **Access bundle** list offers only the bundles it isn't in yet. Click **Not now** to finish without a bundle.

The **Gateways** table lists each gateway with its **Access bundles**, its **Connection check** result (**Passed**, or **Skipped**, with the reason you gave under **Details**), when it was added, and **Add to bundle** and **Remove** actions; on a row that is already in a bundle, the add action reads **Add to another bundle**. For a gateway that is already registered, skip the dialog's first step: click the add action in the gateway's row of the **Gateways** table, which opens the dialog at the bundle step. Entering the address again in **Connect a gateway** also reaches the bundle step, but unless you skip the check it runs again first, and that run counts toward the check limit.

## Let agents reach the gateway

Claude uses the gateway in the channels where its bundle applies, within the [limits for channels with guests and Slack Connect channels](/docs/claude-tag/admins/federated-access/limits#channels-with-guests-and-slack-connect-channels). A bundle you created in the connect dialog applies nowhere until you choose places; see [Manage federated connections on the Connectors tab](/docs/claude-tag/admins/federated-access/overview#manage-federated-connections-on-the-connectors-tab).

Claude also needs to know the gateway exists. Add a line like this to the scope's [custom instructions](/docs/claude-tag/admins/attach-to-scope#add-custom-instructions):

```text wrap theme={null}
Internal APIs are behind https://gateway.example.com. Call GET /list-services there to see what is available.
```

The sample gateway serves `GET /list-services` for this; an OpenAPI document named in the instructions works as well.

New threads pick up the connection on their own. In a thread already running, ask Claude to use the gateway and include its address. If Claude still can't see the gateway, send [`@Claude !restart`](/docs/claude-tag/users/commands#restart-a-stuck-or-wrong-context-session) in that thread. Claude then continues from a fresh session with your organization's current configuration.

## Verify the connection

[Federated connections](/docs/claude-tag/admins/federated-access/limits#where-federated-connections-work) work only in agent sessions, such as a Slack channel. A test from a personal session, such as a direct message with `@Claude`, won't work.

In a channel where the gateway's connection applies, start a new thread and ask Claude to make a small read through the gateway:

```text wrap theme={null}
@Claude call GET /list-services on https://gateway.example.com and tell me what it returns.
```

If your gateway logs subjects and decisions, confirm the request arrived with a token that passed every check and a subject starting with your **Subject prefix**. [Agent Proxy](/docs/claude-tag/concepts/agent-identity#agent-proxy) attaches the token at the network boundary, outside the sandbox.

To disconnect a gateway, click **Remove** in the gateway's row of the **Gateways** table and confirm with **Remove gateway**. Claude stops using the gateway at once. A token issued before the removal stays valid until it expires, within 10 minutes.

## Common errors

One message comes up while connecting. **"The check didn't pass"** means the gateway isn't reachable from the internet over HTTPS, its root route doesn't answer an empty `POST` directly, or the subject check is missing or rejects the **Control subject**. See [The check didn't pass](/docs/claude-tag/admins/federated-access/troubleshooting#the-check-didn%E2%80%99t-pass).

A bundle-step note that the gateway is already in a bundle isn't an error; the **Access bundle** list then offers the bundles it isn't in yet. To use the gateway in more channels without adding it to another bundle, apply a bundle it's in wherever you need the gateway; see [Manage federated connections on the Connectors tab](/docs/claude-tag/admins/federated-access/overview#manage-federated-connections-on-the-connectors-tab).

For other dialog messages, see [Troubleshoot federated agent access](/docs/claude-tag/admins/federated-access/troubleshooting).

If Claude reports HTTP 403 with a reason that starts with [`request blocked: federated connections work only in agent sessions`](/docs/claude-tag/admins/federated-access/troubleshooting#request-blocked-federated-connections-work-only-in-agent-sessions), the request came from a personal session, such as a direct message with `@Claude`. A personal session runs under a person's own account. [Federated connections](/docs/claude-tag/admins/federated-access/limits#where-federated-connections-work) work only in agent sessions, so test again from a new thread in a Slack channel where the connection [applies](/docs/claude-tag/admins/attach-to-scope#how-scopes-inherit).

## Related resources

* [Give Claude access](/docs/claude-tag/admins/add-connections): the bundle and connection model
* [Attach a bundle to a scope](/docs/claude-tag/admins/attach-to-scope): where a gateway connection applies
* [Identity token reference](/docs/claude-tag/admins/federated-access/token-reference): every claim in the token, lifetimes, and key rotation
* [Troubleshoot federated agent access](/docs/claude-tag/admins/federated-access/troubleshooting): console and runtime errors for every connection type
* [Sample gateway](https://github.com/anthropics/claude-tag-wif-gateway-sample): a reference gateway with offline tests