# Connect a Google Cloud identity
Source: https://claude.com/docs/claude-tag/admins/federated-access/gcp

Let Claude call Google Cloud through workload identity federation with a short-lived identity token instead of a service account key. Covers the pool, provider, and IAM grants to create, with or without a service account, and how to connect the identity in the console.

> [!NOTE]
>
> Google Cloud identities are connected on the [**Federated agent access**](https://claude.ai/admin-settings/claude-tag/federated-cloud-access) page, under **Claude Tag** in the admin settings sidebar. Use its **Cloud roles** section. Connecting an identity needs an organization Owner, or an admin with full Claude Tag management permission.

With a Google Cloud identity connection, Claude exchanges a short-lived identity token at a workload identity pool you create and calls Google Cloud APIs with the result. No service account key is stored in Claude. The token names your organization and the [agent](/docs/claude-tag/concepts/agent-identity) making the request (Claude's identity in one Slack channel), and your pool's attribute condition decides which tokens to accept. If someone else manages your Google Cloud project, give them the values from Claude's admin settings and the settings below; the console steps need an organization Owner or a [Claude Tag admin](/docs/claude-tag/admins/restrict-access#delegate-claude-tag-administration).

Before you start, decide whether Claude acts as the federated identity itself, with roles granted to it directly, or as a service account you create. Both forms are covered below.

## Before you begin

* You're an organization Owner, or an admin with full Claude Tag management permission.
* You can create a workload identity pool and provider in a Google Cloud project (any project; it doesn't have to own the resources) and grant IAM roles on the resources Claude will use. Use a workload identity pool; workforce identity pools aren't supported.
* If an organization policy restricts which issuers your workload identity pools may trust, allow `https://identity.anthropic.com/agents` first.
* You know which Google API hosts Claude will call, for example `storage.googleapis.com`.

## Copy the values from the console

In **Cloud roles**, click **Connect a Google Cloud identity** and copy the **Issuer** and **Subject prefix** rows from the **Set the workload identity provider to accept these values** card (the **JWKS URL** row isn't needed, because Google reads the keys from the issuer). The card also has a **Tenant ID for tokens** row with your organization ID, and an **Attribute condition** row holding the prefix form of the condition in [Create the pool and provider in Google Cloud](#create-the-pool-and-provider-in-google-cloud). Then click **Cancel**; you connect the identity after setting up Google Cloud.

| Value | What it is |
| :- | :- |
| Issuer | `https://identity.anthropic.com/agents`. The issuer URL of the provider you create in the pool. |
| Subject prefix | `wimse://identity.anthropic.com/org/<your organization ID>/agent/`. Every token's subject starts with this prefix and ends with one agent's ID. The organization ID between `/org/` and `/agent/` is also the value of the token's `tenant` claim. |

## Create the pool and provider in Google Cloud

Create a workload identity pool and an OpenID Connect (OIDC) provider in it with these settings. Replace `<your organization ID>` with the ID from your **Subject prefix**.

| Setting | Value |
| :- | :- |
| Issuer URL | `https://identity.anthropic.com/agents` |
| Allowed audiences | Leave at Google's default, the provider's own resource name, which Google accepts with or without a leading `https:`. Claude sends the name exactly as you enter it in Claude's admin settings, so if you pin allowed audiences instead, pin that same spelling. |
| Attribute mapping | `google.subject` = `assertion.sub`. You can also map `attribute.org` = `assertion.tenant`, which lets you grant roles to all of your organization's agents as one principal set in [Grant access](#grant-access). |
| Attribute condition | `assertion.sub == "<full subject>"` for one agent. To allow several agents, join one comparison per agent with CEL's or operator. To admit every agent in your organization instead, `assertion.sub.startsWith("wimse://identity.anthropic.com/org/<your organization ID>/agent/")`. |

Google doesn't require an attribute condition, and nothing checks it for you. Without one, agents of every other Claude Tag organization can authenticate to your pool, because every organization's tokens come from the same issuer; see [Authorize on the subject](/docs/claude-tag/admins/federated-access/token-reference#authorize-on-the-subject). The condition on `assertion.sub` is the subject check every connection type needs. The exact form accepts only the agents you list, and the prefix form accepts every agent in your organization, because every subject carries your organization ID between `/org/` and `/agent/`.

Listing exact subjects is the strongest form. The prefix form is the minimum, and it admits every agent in your organization to the pool. With the prefix form, you can still grant IAM roles only to individual agents' `principal://` members, as shown under [Grant access](#grant-access). [Copy a channel's subject from its **Advanced** tab](/docs/claude-tag/admins/federated-access/token-reference#find-the-subject-for-a-channel) in Claude's admin settings. If the tab doesn't show one, learn it from Cloud Audit Logs after a first exchange. When a Slack channel is deleted and recreated, the new channel's agent has a new ID. A channel's agent ID can also change when it's [shared with another workspace in your Enterprise Grid](/docs/claude-tag/admins/federated-access/token-reference#subject) or stops being shared. In either case, update the condition, the grants, and the [VPC Service Controls rules](#allow-the-connection-through-a-vpc-service-controls-perimeter) that name the agent. Before you add a subject to any of them, check that it starts with your **Subject prefix**.

A condition that lists exact subjects [refuses each new agent](/docs/claude-tag/admins/federated-access/troubleshooting#a-connection-works-in-one-channel-but-not-in-a-new-one) until you add its subject. If your [IAM grants](#grant-access) or [VPC Service Controls rules](#allow-the-connection-through-a-vpc-service-controls-perimeter) name individual agents, add the new agent to those too, whichever form the condition uses. A new channel gets its own agent, except in cases such as a public channel shared across workspaces in your Enterprise Grid. Each group DM also gets its own agent, and so does each [direct message from a member without a Claude account](/docs/claude-tag/admins/restrict-access#direct-messages-from-members-without-a-claude-account).

After a public channel is shared inside your Enterprise Grid, [other sessions can use its agent ID](/docs/claude-tag/admins/federated-access/token-reference#subject), such as sessions in other public channels shared the same way. A rule pinned to that agent's subject accepts tokens from all of them.

Mapping `attribute.org` from `assertion.tenant` is optional. The `tenant` claim carries the same organization ID as the subject, so the condition `attribute.org == "<your organization ID>"` is the prefix check in claim form. The mapping is standard Google attribute mapping.

## Grant access

Choose one of the two forms. The console step "Name the service account, or leave the field empty" depends on your choice.

> [!WARNING]
>
> In either form, don't grant the federated identity or the service account any permission that lets Claude run its own code as a service account, for example on a virtual machine. That code could obtain a Google credential that works outside Claude. Check the roles you grant for permissions such as these:
>
> * **`iam.serviceAccounts.actAs`**: lets Claude attach a service account to a workload it can create. The **Service Account User** role (`roles/iam.serviceAccountUser`) includes this permission. The [form with a service account](#with-a-service-account) works without it.
> * **`aiplatform.customJobs.create`**: lets Claude run a custom training job, even without `iam.serviceAccounts.actAs`. The **Agent Platform User** role (`roles/aiplatform.user`) includes this permission and others that run code. To let Claude call models, grant a custom role with `aiplatform.endpoints.predict` instead.
>
> Google Cloud's basic roles **Owner**, **Editor**, **Admin**, and **Writer** include both permissions.

### Without a service account

Grant IAM roles on each resource directly to the federated identity. To grant a role to one agent, use the agent's full subject, unescaped, for example `principal://iam.googleapis.com/projects/123456789/locations/global/workloadIdentityPools/claude/subject/wimse://identity.anthropic.com/org/<your organization ID>/agent/<agent ID>`.

To grant a role to all of your organization's agents at once, map `attribute.org` from `assertion.tenant` as described under [Create the pool and provider in Google Cloud](#create-the-pool-and-provider-in-google-cloud), and use the principal set

```text wrap theme={null}
principalSet://iam.googleapis.com/projects/123456789/locations/global/workloadIdentityPools/claude/attribute.org/<your organization ID>
```

with your project number, pool ID, and organization ID.

Grant only what Claude needs, and grant nothing to the pool-wide principal set (`principalSet://…/workloadIdentityPools/claude/*`). In this form, don't grant the federated identity any permission that mints credentials, such as `iam.serviceAccounts.getAccessToken`, `iam.serviceAccounts.signJwt`, or service account key creation, because Claude could then obtain a Google credential that works outside Claude. (The form with a service account grants one such permission on purpose, on one service account.)

### With a service account

Create a dedicated service account in any project and grant it the roles Claude needs. The console accepts only addresses of the form `<name>@<project>.iam.gserviceaccount.com`, so the default Compute Engine and App Engine service accounts can't be used. Enable the IAM Service Account Credentials API in the service account's project. Then grant the **Workload Identity User** role (`roles/iam.workloadIdentityUser`) to the same `principalSet://` or `principal://` member as in [Without a service account](#without-a-service-account), on the service account's own IAM policy rather than on the project. Don't grant the service account any permission to mint further credentials or create keys.

## Limit access outside your Google Cloud organization

By default, Claude can reach a resource in any project that grants the identity access, including a project outside your Google Cloud organization. To limit that reach, create a [Principal Access Boundary policy](https://docs.cloud.google.com/iam/docs/principal-access-boundary-policies) that lists your organization, folders, or projects. The policy is optional, so skip it if Claude should reach other organizations.

Check these limits before you create the policy:

* **Covered permissions**: Google Cloud blocks only [the permissions it lists](https://docs.cloud.google.com/iam/docs/pab-blocked-permissions) for the policy's enforcement version. The identity can still use an unlisted permission outside your organization.
* **Public resources**: the identity loses access to Google-owned public resources, such as BigQuery public datasets, unless you make it eligible for resources in the Google-owned organization.

You need `roles/iam.principalAccessBoundaryAdmin` on the organization to create the policy. To bind the policy, you need `roles/iam.principalAccessBoundaryUser` on the organization, plus a role for the principal set. [Bind the policy](https://docs.cloud.google.com/iam/docs/principal-access-boundary-policies-create) to the principal set that holds the identity Claude acts as:

* **Without a service account**: bind the policy to the workload identity pool's principal set, which holds all identities in the pool.
* **With a service account**: bind the policy to the principal set of the service account's project, and list that project in the policy, because Google's list covers permissions on service accounts. The set holds all service accounts, workload identity pools, and Google Cloud agent identities in the project, so use a dedicated project or a binding condition on `principal.type` or `principal.subject`.

After you bind the policy, Google Cloud blocks covered permissions on resources that none of the identity's policies include, whatever roles those resources grant.

## Connect the identity in the console

**1. Open the Connect a Google Cloud identity dialog**

In **Cloud roles**, click **Connect a Google Cloud identity**.

**2. Enter the provider resource name**

In the **Workload identity provider** field, enter `//iam.googleapis.com/` followed by the provider's full name as Google reports it, for example `//iam.googleapis.com/projects/123456789/locations/global/workloadIdentityPools/claude/providers/agents`. Use the project number, not the project ID (find it on the project's dashboard in the Google Cloud console). The value is stored as you type it and is the token's audience.

**3. Name the service account, or leave the field empty**

In the **Service account to act as (optional)** field, enter the service account's email, for example `claude@my-project.iam.gserviceaccount.com`, if you chose the form with a service account. Leave the field empty to have Claude act as the federated identity itself. The connection is named after the service account, or after the provider's ID (the last part of its resource name) when there is none.

**4. Decide whether to block credential minting**

The **Block requests that mint new credentials** checkbox is selected by default. With it selected:

* [Agent Proxy](/docs/claude-tag/concepts/agent-identity#agent-proxy) refuses calls Claude makes with this identity to Google endpoints it recognizes as creating keys, tokens, or other credentials, even if IAM would allow the call. The block is best effort and doesn't replace least-privilege IAM. It may not catch some calls that create or read keys, passwords, or tokens.
* Requests to a list of services that deal in credentials are refused entirely. See [what the credential-minting block refuses](/docs/claude-tag/admins/federated-access/limits#what-the-credential-minting-block-refuses) on the limits page.
* On other services, tool calls to Google's Model Context Protocol (MCP) endpoints aren't checked. See [how to keep Claude off those endpoints](/docs/claude-tag/admins/federated-access/limits#google-mcp-endpoints-and-the-credential-minting-block).
* gRPC calls are refused, so tell Claude in the custom instructions to use the REST transport of client libraries such as Spanner, Bigtable, Firestore, and Pub/Sub.

If Claude needs one of the refused services, clear the checkbox and rely on your IAM grants alone. The token exchange itself, including acting as the service account, happens inside Agent Proxy and isn't affected by this checkbox or by the allowed hosts.

**5. Add the allowed Google hosts**

In the **Allowed Google hosts** field, enter the hosts Claude needs, for example `storage.googleapis.com`. Google API hosts serve every Google Cloud project, so read [Shared cloud hosts](/docs/claude-tag/admins/federated-access/limits#shared-cloud-hosts) before you choose them. A wildcard as the leftmost label, such as `*.storage.googleapis.com`, matches any subdomain but not the name itself. Every host must be `googleapis.com`, a subdomain of it, or a subdomain of `clients6.google.com`. You can change the list later from the connection's [**Edit connection** dialog](/docs/claude-tag/admins/add-connections#set-allowed-websites), which you open from the connection's row on the **Claude's connectors** tab; see [Manage federated connections on the Connectors tab](/docs/claude-tag/admins/federated-access/overview#manage-federated-connections-on-the-connectors-tab).

**6. Confirm the attribute condition**

Select the checkbox labeled **The provider's attribute condition requires the subject prefix shown above**. The **Connect identity** button stays disabled until you do. Select the checkbox only if the provider's attribute condition pins `assertion.sub` to one or more full subjects under your **Subject prefix**, or at minimum pins `assertion.sub` to your **Subject prefix** (or, if you mapped it, `attribute.org` to your organization ID), as described under [Create the pool and provider in Google Cloud](#create-the-pool-and-provider-in-google-cloud).

**7. Choose a bundle and connect**

Choose a bundle from the **Access bundle** list, or create one: click **New bundle** if the dialog shows it, enter a **Bundle name**, and click **Create bundle**. Then click **Connect identity**. This creates a [connection](/docs/claude-tag/admins/add-connections) in that bundle, with the hosts you entered under **Allowed hosts**. The same provider can be connected more than once, for example once with a service account and once without, as long as no two Google Cloud connections in one bundle share a host under **Allowed hosts**. Each connection applies wherever its bundle applies.

The **Cloud roles** table has **Role**, **Access bundle**, **Allowed hosts**, **Added**, and **Actions** columns. Each connection's name appears under **Role** with the provider and a **Google Cloud** chip beneath it, which also names the service account when the connection acts as one, and **Remove** is under **Actions**.

## Let agents use the identity

Claude uses the identity in the channels where its bundle applies, within the [limits for channels with guests and Slack Connect channels](/docs/claude-tag/admins/federated-access/limits#channels-with-guests-and-slack-connect-channels). A bundle you created in the connect dialog applies nowhere until you choose places; see [Manage federated connections on the Connectors tab](/docs/claude-tag/admins/federated-access/overview#manage-federated-connections-on-the-connectors-tab).

Claude also needs to know what the identity is for. Add a line like this to the scope's [custom instructions](/docs/claude-tag/admins/attach-to-scope#add-custom-instructions):

```text wrap theme={null}
Use the Cloud Storage JSON API at storage.googleapis.com to read the bucket example-reports. Google Cloud access is already set up.
```

[Agent Proxy](/docs/claude-tag/concepts/agent-identity#agent-proxy) exchanges the token and attaches the resulting Google credential to each request at the network boundary, outside the sandbox. Some Cloud Storage requests [don't work through the connection](/docs/claude-tag/admins/federated-access/limits#cloud-storage-requests-and-tools).

New threads pick up the connection on their own. In a thread already running, ask Claude to use Google Cloud. If Claude still can't, send [`@Claude !restart`](/docs/claude-tag/users/commands#restart-a-stuck-or-wrong-context-session) in that thread. Claude then continues from a fresh session with your organization's current configuration.

## Verify the connection

[Federated connections](/docs/claude-tag/admins/federated-access/limits#where-federated-connections-work) work only in agent sessions, such as a Slack channel. A test from a personal session, such as a direct message with `@Claude`, won't work.

In a channel where the identity's connection applies, start a new thread and ask Claude to run a connectivity check. The check reads a bucket's metadata, so the identity needs the `storage.buckets.get` permission on the bucket, and `storage.googleapis.com` must be under the connection's **Allowed hosts**. Send Claude this prompt, replacing `example-reports` with a bucket the identity can read:

```text wrap theme={null}
@Claude Connectivity check for this channel's Google Cloud connection. Please run exactly:

curl -sS -o /tmp/resp.txt -w '%{http_code}' https://storage.googleapis.com/storage/v1/b/example-reports

and tell me the HTTP status code it prints, then paste the contents of /tmp/resp.txt.
```

A status of 200 with a JSON body whose `kind` is `storage#bucket` means the token exchange and the API call both worked. For log evidence, enable Data Access audit logs beforehand for the Security Token Service API, for Cloud Storage, and, with a service account, for the IAM Service Account Credentials API, because Google keeps them off by default. The Security Token Service entry records the token exchange. If Google refuses the exchange, the entry can show the reason, which Claude's own error doesn't show. Google [doesn't log every refused exchange](/docs/claude-tag/admins/federated-access/troubleshooting#google-cloud-refuses-the-token-exchange), so a missing entry doesn't mean that no token was sent. The Cloud Storage entry shows the caller as the service account, or as the federated identity with the agent's full subject.

If Claude reports that the request was refused, check these causes first:

* A token refused by your provider usually means the attribute condition didn't accept it. Check the organization ID in the condition, then the issuer URL and the allowed audience.
* A permission error on the API call means the role grant is missing or too narrow, or a [VPC Service Controls perimeter](#allow-the-connection-through-a-vpc-service-controls-perimeter) refused the call.

See [Troubleshoot federated agent access](/docs/claude-tag/admins/federated-access/troubleshooting) for the errors Claude shows and the other causes.

To disconnect an identity, click **Remove** in the identity's row of the **Cloud roles** table, then **Remove role** in the confirmation. Claude stops using the identity within about a minute, in existing threads as well as new ones, and the connection is removed from its bundle. A Google credential from an earlier exchange stays valid with Google until it expires. To end the trust on the Google side as well, delete the provider or remove the IAM bindings. If you added [VPC Service Controls rules](#allow-the-connection-through-a-vpc-service-controls-perimeter) for the identity, remove the ones that nothing else uses.

## Allow the connection through a VPC Service Controls perimeter

If a project that the connection uses is inside a [VPC Service Controls](https://docs.cloud.google.com/vpc-service-controls/docs/overview) perimeter, the perimeter can refuse Claude's requests. For each request in the table, check whether its project is inside a perimeter that restricts the API. If it is, add an [ingress rule](https://docs.cloud.google.com/vpc-service-controls/docs/ingress-egress-rules) to that perimeter.

| Request | API | Project | Identity to allow |
| :- | :- | :- | :- |
| Exchange Claude's token | `sts.googleapis.com` | The workload identity pool's project | Any identity (`ANY_IDENTITY`) |
| Act as the service account, if the connection names one | `iamcredentials.googleapis.com` | The service account's project | The federated identity |
| Call a Google API | The API Claude calls, such as `storage.googleapis.com` | The project that holds the resource | The service account, or the federated identity if the connection doesn't name a service account |

Use these settings in the ingress rules:

* **Federated identity**: enter the same `principal://` or `principalSet://` member that you [granted access to](#grant-access). If a rule names individual agents, update it when you add an agent or [an agent's ID changes](#create-the-pool-and-provider-in-google-cloud).
* **Source**: allow any source (an access level of `*`). An access level for [Anthropic's published IP addresses](/docs/claude-tag/admins/network-requirements) doesn't admit Claude's requests, because they reach your perimeter from inside Google Cloud. They come from more than one Google Cloud project that Anthropic owns. The projects can change without notice, so don't admit them by number.

If one request uses resources both inside and outside the perimeter, such as a BigQuery job outside it that reads a dataset inside it, also add an [egress rule](https://docs.cloud.google.com/vpc-service-controls/docs/ingress-egress-rules). Allow only the identity that calls the Google API, and only the API and the outside project that the request uses. The rule lets that identity move data out of the perimeter to that project, within its IAM roles.

A perimeter change can take up to 30 minutes to take effect. To confirm the rules work, ask Claude to run the request that failed.

### What each VPC Service Controls ingress rule allows

* **Exchange Claude's token**: anyone can send a token to any workload identity pool in the project, because Google [requires this rule to allow any identity](https://docs.cloud.google.com/iam/docs/secure-iam-vpc-sc). Each pool's provider still decides which tokens to accept. Before you add the rule, check that Claude's provider has its [attribute condition](#create-the-pool-and-provider-in-google-cloud) and that every other provider in the project accepts only tokens you trust. To keep other pools out of the rule, put Claude's pool in a project of its own.
* **Act as the service account**: the federated identity can ask for credentials for service accounts in the project. IAM still decides which service accounts it can act as.
* **Call a Google API**: the identity can call that API in the project. Its IAM roles still decide what it can read or change. To allow less, limit the rule to [specific methods](https://docs.cloud.google.com/vpc-service-controls/docs/supported-method-restrictions) where Google supports it.

The last two rules admit the identity from any network, so the perimeter doesn't stop someone who steals its credentials. If you use a service account, don't create keys for it.

## Common errors

Two messages come up while connecting:

* **A message that a connection "already covers" a host "in this bundle"**: another Google Cloud connection in the bundle you chose already has that host under **Allowed hosts**, so Claude would never use the new connection for it. Remove the shared host or choose another bundle.
* **A rejected Workload identity provider or Service account to act as value**: the value doesn't match the form the field describes, usually because the resource name carries the project ID instead of the project number, or the service account is a default one.

For other dialog messages, see [Troubleshoot federated agent access](/docs/claude-tag/admins/federated-access/troubleshooting).

If Claude reports HTTP 403 with a reason that starts with [`request blocked: federated connections work only in agent sessions`](/docs/claude-tag/admins/federated-access/troubleshooting#request-blocked-federated-connections-work-only-in-agent-sessions), the request came from a personal session, such as a direct message with `@Claude`. A personal session runs under a person's own account. [Federated connections](/docs/claude-tag/admins/federated-access/limits#where-federated-connections-work) work only in agent sessions, so test again from a new thread in a Slack channel where the connection [applies](/docs/claude-tag/admins/attach-to-scope#how-scopes-inherit).

## Related resources

* [Give Claude access](/docs/claude-tag/admins/add-connections): the bundle and connection model
* [Attach a bundle to a scope](/docs/claude-tag/admins/attach-to-scope): where an identity connection applies
* [Identity token reference](/docs/claude-tag/admins/federated-access/token-reference): every claim in the token, lifetimes, and key rotation
* [Limits](/docs/claude-tag/admins/federated-access/limits): what the credential-minting block refuses, and the other limits for Google Cloud identities
* [Troubleshoot federated agent access](/docs/claude-tag/admins/federated-access/troubleshooting): console and runtime errors for every connection type
* [BigQuery](/docs/claude-tag/admins/connections/bigquery): the stored-key alternative for one Google service