# Limits for federated agent access
Source: https://claude.com/docs/claude-tag/admins/federated-access/limits

Counts, lengths, lifetimes, and unsupported configurations for Claude Tag's federated agent access: gateways, AWS roles, Google Cloud identities, and authorization servers.

This page collects the fixed limits of Federated agent access in one place.

## Where federated connections work

Federated connections are available to Claude in Slack channels, where it acts under your organization's [agent identity](/docs/claude-tag/concepts/agent-identity). They aren't available in one-to-one direct messages from members who have connected a Claude account, which run on the individual's own claude.ai account, and they need an Anthropic-hosted environment; Claude can't use them in a [self-hosted environment](/docs/claude-tag/concepts/security-and-data).

### Channels with guests and Slack Connect channels

The [**How should Claude work in channels with guests**](/docs/claude-tag/admins/restrict-access#restrict-guest-channels) setting decides whether Claude answers in a channel that includes a Slack guest, or in a [Slack Connect channel](/docs/claude-tag/admins/restrict-access#slack-connect-channels), one shared with another company. To let Claude use a federated connection there, attach the connection's [bundle](/docs/claude-tag/concepts/glossary#access-bundle) as follows, without limiting it to certain kinds of channel.

A channel created at the Enterprise Grid organization level counts as shared across workspaces, even if it appears in only one.

In a channel that isn't shared across workspaces in your Enterprise Grid:

* **With a guest under Channel only, or in Slack Connect**: [attach the bundle directly to the channel](/docs/claude-tag/admins/attach-to-scope#attach-to-a-channel). A bundle inherited from the workspace or the **Slack** page isn't enough. Neither is a [channel rule](/docs/claude-tag/admins/attach-to-scope#attach-a-bundle-to-channels-by-name), even one set for these channels. Tell Claude about the connection in the channel's own [custom instructions](/docs/claude-tag/admins/attach-to-scope#add-custom-instructions), because inherited instructions don't apply.
* **With a guest under Full access, outside Slack Connect**: attach the bundle to the channel, its workspace, or the **Slack** page. A channel rule isn't enough.

With a guest under **Channel only**, or in Slack Connect, a [routine](/docs/claude-tag/concepts/glossary#routine) can be refused an identity token even when the bundle is attached directly to the channel. Set up a routine that needs a federated connection in a channel that has no guests and isn't shared, and attach the bundle directly to that channel.

In a channel [shared across workspaces in your Enterprise Grid](/docs/claude-tag/admins/restrict-access#channels-shared-across-workspaces-in-your-enterprise-grid) but not with another company:

* **Under Channel only, with or without a guest**: Claude can't use federated connections, even from a bundle attached directly to the channel.
* **With a guest under Full access**: attach the bundle to the **Slack** page, which also applies it in other channels. Tell Claude about the connection in that page's custom instructions.

> [!WARNING]
>
> Where Claude can use a federated connection, it can use it for anyone it answers there, including guests and the other company's people. The [identity token](/docs/claude-tag/admins/federated-access/token-reference#claims) doesn't name the person who asked, so grant that channel's agent only the access you'd give everyone in the channel.
>
> * **Other items in the bundle**: the same people can have Claude use the bundle's other connectors and repositories, so attach a bundle that holds only what they may use.
> * **Instructions**: the same people can have Claude repeat the instructions it follows there, so include only what they may know.
> * **Public channels shared across workspaces**: [sessions in other channels can use the same agent ID](/docs/claude-tag/admins/federated-access/token-reference#subject), so grant that agent only the access you'd give everyone in those channels too.

## Identity token

| Limit | Value |
| :- | :- |
| Token lifetime | 10 minutes. Tokens can't be revoked before they expire. When you remove a gateway, Claude stops using it at once; when you remove a cloud role or authorization server, within about a minute (current behavior, may change). A token issued before the removal stays valid until it expires. |
| New tokens | Your organization's agents can request 1,000 tokens at once, then 200 a minute, counted across all connections (current behavior, may change). Past that, a request that needs a new token can fail with [HTTP 503](/docs/claude-tag/admins/federated-access/troubleshooting#credential-injection-temporarily-unavailable-retry-the-request). |
| Signing algorithm | ES256 only. |
| Claims | See the [identity token reference](/docs/claude-tag/admins/federated-access/token-reference#claims); verifiers must ignore claims they don't recognize. |

## Gateways

| Limit | Value |
| :- | :- |
| Registered addresses per organization | 5, counting gateways and authorization-server audience addresses together. |
| Token reuse | Claude reuses a token for a session's requests to the same gateway for about five minutes, half the token's lifetime, or until the gateway answers 401 to it (current behavior, may change). A busy session can use many tokens at the same time, so a gateway sees both repeated and new `jti` values. |
| Gateway address | An HTTPS host name only, with no path, port, query, or trailing slash. The host name needs a domain, like `gateway.example.com`, uses only letters, numbers, hyphens, and dots, and has at most 253 characters (current behavior, may change). The console rejects an IP address, a private-network name, an Anthropic-owned host, or a host cloud providers use for token exchange, and names the reason. The connection check also refuses a host name that resolves to a private address. |
| [Allowed websites](/docs/claude-tag/admins/add-connections#set-allowed-websites) on the gateway's connection | Exactly the gateway's host, the only host Claude sends the token to. It can't be widened or given a wildcard. |
| Connection check | Runs only against an HTTPS host with no path. The console sends two `POST` requests to the address, each with an empty body and a test token, doesn't follow redirects, and can take up to a minute. [Connect a gateway](/docs/claude-tag/admins/federated-access/connect-a-gateway) lists the expected responses. The console refuses a check that runs many times in quick succession and says how long to wait. |
| Same address twice in one organization | Entering an address that is already registered runs the connection check again (unless you skip it) without changing the stored result, then moves to the bundle step. The run counts toward the check limit. |

## AWS roles

| Limit | Value |
| :- | :- |
| **Role ARN** | A commercial-partition IAM role, `arn:aws:iam::<account>:role/<name>`. AWS GovCloud and AWS China roles aren't supported. |
| **Allowed AWS hosts** | Hosts ending in `.amazonaws.com` only, for example `s3.us-east-1.amazonaws.com` or `*.amazonaws.com`. |
| Role session | 1 hour. The exchange doesn't ask for a longer session, so raising the role's maximum session duration has no effect. Claude can reuse a role session's credentials for the same agent until shortly before they expire. If AWS keeps answering requests with 403, Claude signs in again within about five minutes (current behavior, may change). An agent can have several role sessions at the same time. |
| Token audience | `sts.amazonaws.com`, the same for every organization. Condition the trust policy on the `sub` claim as well as the audience; see [Authorize on the subject](/docs/claude-tag/admins/federated-access/token-reference#authorize-on-the-subject). |
| One connection per role | A role can be connected once in your organization. |

## Google Cloud identities

| Limit | Value |
| :- | :- |
| **Workload identity provider** | The full resource name of a provider in a workload identity pool under a numeric project, `//iam.googleapis.com/projects/<number>/locations/global/workloadIdentityPools/<pool>/providers/<provider>`. Workforce identity pools aren't supported. |
| **Service account to act as** | Optional. A service account, `<name>@<project>.iam.gserviceaccount.com`. Default compute and App Engine service accounts aren't accepted. Leave it empty to call Google Cloud as the federated identity itself. |
| **Allowed Google hosts** | `googleapis.com`, a subdomain of it, or a subdomain of `clients6.google.com`. |
| OAuth scope | `https://www.googleapis.com/auth/cloud-platform`, always, with no setting to change it. On Google Cloud APIs, IAM decides what the credential can do. An API that needs an OAuth scope of its own answers 403 whatever IAM allows; see [The cloud API answers 403 after a successful exchange](/docs/claude-tag/admins/federated-access/troubleshooting#the-cloud-api-answers-403-after-a-successful-exchange). |
| **Block requests that mint new credentials** | On by default. When on, requests to Google's credential-minting and credential-delivering endpoints are refused, including over gRPC; see [What the credential-minting block refuses](#what-the-credential-minting-block-refuses). The block is best effort and doesn't replace least-privilege IAM. |
| Google Cloud connections in one bundle | No two Google Cloud connections in the same bundle can cover the same host under **Allowed hosts**, whatever their providers or service accounts. A wildcard such as `*.googleapis.com` covers every subdomain but not `googleapis.com` itself. The same provider can be connected again with different hosts, or in another bundle. |

### What the credential-minting block refuses

With **Block requests that mint new credentials** on, Agent Proxy refuses these requests before they reach Google, whatever IAM would allow (current behavior, may change):

* Every request to these services, whether the service is named in the host or in the path: Security Token Service, IAM, IAM Service Account Credentials, API Keys, Firebase Authentication (Identity Toolkit and Secure Token), Cloud Workstations, Cloud SQL Admin, AlloyDB, Connect Gateway, GKE Hub, Certificate Authority Service, Public Certificate Authority, Identity-Aware Proxy, Apigee, Secret Manager, Parameter Manager, OS Login, Cloud Shell, Cloud Identity, the Google Workspace Admin SDK, Android Enterprise (Google Play EMM), Android Management, Cloud KMS, Cloud Tasks, Cloud Scheduler, Eventarc, Workflows and Workflow Executions, API Gateway, Application Integration, Deployment Manager, Cloud Build, Cloud Composer, Dataform, AI Platform Training and Prediction, Google Kubernetes Engine, Backup for GKE, Backup and DR, Migrate to Virtual Machines, Dataproc, OS Config, Dialogflow, Storage Transfer Service, BigQuery Data Transfer Service, and Vertex AI Workbench.
* On every other Google service, methods whose response carries a credential or signature, matched by method name. For example `generate`, `refresh`, `exchange`, `fetch`, or `acquire` methods ending in `Token`, `Cert`, `Certificate`, `Credential`, `Credentials`, `Url`, `Secret`, `Password`, `Key`, `Wallet`, or `AuthCode`, and `exchangeAppAttestAssertion` and `exchangeAppAttestAttestation`.
* Signing methods: `sign`, `signJwt`, `signBlob`, `signSshPublicKey`, and their `asymmetric`, `mac`, and `raw` forms.
* `show`, `reset`, or `retrieve` methods ending in `Credential`, `Credentials`, `Password`, `Secret`, `SecretKey`, or `AuthorizationCode`, plus `add` or `import` methods ending in `PublicKey`, `addAuthToken`, `addTokenAuthUser`, and methods starting with `signUp` or `signIn`.
* `setIamPolicy` on any resource, and Compute Engine `setMetadata`, `setCommonInstanceMetadata`, `updatePerInstanceConfigs`, `patchPerInstanceConfigs`, `createInstances`, `setInstanceTemplate`, `adoptInstances`, instance updates, instance settings writes, managed instance group creation and updates, and resize request creation.
* Cloud Storage JSON API requests that create HMAC keys, or that use `POST`, `PUT`, or `PATCH` on IAM or ACL settings.
* Cloud Storage requests with a query parameter whose name contains `action`, including XML API requests for HMAC keys. To list, update, or delete HMAC keys, use the JSON API.
* `POST` requests whose whole path is `/`, `/upload`, `/download`, or `/resumable`, on a Google API host other than `BUCKET_NAME.storage.googleapis.com`. To delete several Cloud Storage objects at once, make sure that the connection's **Allowed hosts** cover the host you use:
  * **Through a regional endpoint**: put the bucket name in the path, as in `POST https://storage.us-central1.rep.googleapis.com/BUCKET_NAME?delete`.
  * **From a bucket named `upload`, `download`, or `resumable`**: use the bucket's own host, as in `POST https://upload.storage.googleapis.com/?delete`.
* IAM service account key creation and upload, and creating or listing Firestore user credentials (`userCreds`).
* Reads of API Keys `keyString`, Memorystore `authString`, and Memorystore for Redis Cluster auth tokens.
* Pub/Sub subscription creation, update, and `modifyPushConfig`, and Cloud Monitoring uptime check creation and changes.
* Requests to the `aiplatform` API for extensions, and requests to the `ces` API other than a `POST` that runs a session.
* Google's OAuth 2.0 token endpoint (`oauth2.googleapis.com/token`), HTTP batch requests (a path that starts with `/batch`; send each call separately instead), and any request framed as gRPC, gRPC-Web, or `$rpc`.
* Requests with a form body, such as a `POST` sent as `application/x-www-form-urlencoded` or `multipart/form-data`, and requests with a body on a method other than `POST`, `PUT`, or `PATCH`.
* Requests with a `$httpMethod`, `$req`, `$ct`, or `$httpHeaders` query parameter, a broken percent escape, or a `;` or double-encoded slash (`%252F`) in the path.

The block is best effort: it may not catch some calls that create or read keys, passwords, or tokens, or that change who has access. For example, on services that it doesn't refuse entirely, it [doesn't check tool calls to Google's MCP endpoints](#google-mcp-endpoints-and-the-credential-minting-block). Those calls can do the same thing as a listed request.

On other services, reads such as `getIamPolicy`, `testIamPermissions`, and `tokeninfo` pass, and so does Bigtable's `generateConsistencyToken`, which returns no credential. If Claude needs one of the refused services, remove the identity in the **Cloud roles** table, connect it again with the **Block requests that mint new credentials** checkbox cleared, and rely on IAM alone.

### Google MCP endpoints and the credential-minting block

Some Google APIs also serve a Model Context Protocol (MCP) endpoint, such as `https://bigquery.googleapis.com/mcp`. The credential-minting block doesn't check which tool Claude calls there. Unless [the block refuses the whole service](#what-the-credential-minting-block-refuses), Claude can call the tools that IAM allows, including ones that create or read credentials or run commands.

To keep Claude from calling these tools with your Google Cloud identities, use these controls together on each Google Cloud connection that applies in the channel:

* **IAM**: don't grant the federated identity or its service account the `mcp.tools.call` permission. Roles such as **MCP Tool User** (`roles/mcp.toolUser`), **Owner**, and **Editor** include it.
* **Allowed hosts**: in the connection's [**Edit connection** dialog](/docs/claude-tag/admins/federated-access/overview#manage-federated-connections-on-the-connectors-tab), list the host of each service that Claude needs, instead of `*.googleapis.com` or `www.googleapis.com`.
* **Path prefixes**: a service's MCP endpoint can share a host with its REST API. In the same dialog, list the REST paths that Claude needs on each of the connection's hosts. Include the API version, as in `/bigquery/v2/` or `/storage/v1/`, because a shorter prefix such as `/storage/` can cover an MCP endpoint too. Uploads and downloads have their own paths, such as `/upload/storage/v1/`, `/download/storage/v1/`, and `/resumable/upload/bigquery/v2/`.

If you remove the identity and connect it again, the new connection has no **Path prefixes** limits until you set them again.

With path prefixes on `storage.googleapis.com`, the Cloud Storage JSON API can't find objects with a slash in their name. For those objects, also list the bucket's XML API path, such as `/example-reports/`, and have Claude use the XML API. Keep the trailing slash, because `/example-reports` also matches other buckets, such as `example-reports-private`. With the slash, the prefix doesn't cover a bulk delete sent to `/example-reports?delete`, so have Claude delete objects one at a time.

## Shared cloud hosts

A host such as `s3.us-east-1.amazonaws.com` or `storage.googleapis.com` serves every customer of that cloud, so the allowed hosts limit which services Claude calls, not which accounts or projects it reaches.

* **AWS roles**: Claude can reach a resource in another AWS account when the role's permissions policy and that resource's policy both allow it. To keep the role inside your organization, name your own resources in the policy or add an `aws:ResourceOrgID` condition. For S3, you can also allow only your bucket's host, such as `example-reports.s3.us-west-2.amazonaws.com`.
* **Google Cloud identities**: Claude can reach a resource in any project that grants the identity access, including a project outside your organization. To limit that reach for the permissions Google lists, [bind a Principal Access Boundary policy](/docs/claude-tag/admins/federated-access/gcp#limit-access-outside-your-google-cloud-organization). Allow only the hosts of the services Claude needs.
* **Provider-wide wildcards**: `*.amazonaws.com` and `*.googleapis.com` allow every host under that domain, including hosts the channel's [environment](/docs/claude-tag/concepts/glossary#environment) doesn't allow. Check each connection in the **Allowed hosts** column of the **Cloud roles** table, and replace the wildcard in the [**Edit connection** dialog](/docs/claude-tag/admins/federated-access/overview#manage-federated-connections-on-the-connectors-tab).

## Unsupported cloud requests and tools

When a cloud connection covers a request, [Agent Proxy](/docs/claude-tag/concepts/agent-identity#agent-proxy) replaces the request's `Authorization` header with the connection's credential. It also rewrites some paths. Both changes stop some requests and tools from working (current behavior, may change).

### AWS requests and tools

These limits apply on the hosts in an AWS connection's **Allowed hosts**:

* **Amazon ECR images**: Docker can't log in to an ECR registry, because Agent Proxy replaces the registry password with an AWS signature.
* **AWS CodeArtifact packages**: package managers such as npm and pip can't use CodeArtifact, because Agent Proxy replaces their CodeArtifact token with an AWS signature.

### Cloud Storage requests and tools

These limits apply on the hosts in a Google Cloud connection's **Allowed hosts**. If Claude doesn't need the connection for Cloud Storage, list only the other Google hosts that it needs there, and [allow `storage.googleapis.com` without a credential](/docs/claude-tag/admins/add-connections#allow-a-host-without-a-credential). Claude can then download Go modules and signed URLs from that host.

* **`gsutil`**: requests fail with a `401` error. Have Claude use `gcloud storage` instead.
* **Objects in folders**: if the connection has **Path prefixes** for the Cloud Storage host, `gcloud storage` can't read objects in folders. Have Claude [use the XML API](#google-mcp-endpoints-and-the-credential-minting-block) for them.
* **Signed URLs**: Agent Proxy adds the connection's token to a request for a signed URL, and Google checks the identity's access instead of the URL's signature. Give the identity access to the object.
* **Go modules**: if the connection covers `storage.googleapis.com`, Go can fail to download large modules, because its default module proxy redirects to a signed URL on that host. Set `GOPROXY` to your own module mirror in the [environment variables for the channel](/docs/claude-tag/admins/customize#configure-the-environment-for-a-scope), and [allow the mirror's host](/docs/claude-tag/admins/add-connections#allow-a-host-without-a-credential). Use a mirror that doesn't redirect to Cloud Storage.

The limits on signed URLs and Go modules also apply to a [connector with a Google service account key](/docs/claude-tag/admins/connections/google#add-the-connector-with-a-service-account) if its **Allowed websites** cover Cloud Storage, as `*.googleapis.com` does. If Claude doesn't need that connector for Cloud Storage, list the Google API hosts that it does need instead.

### Object names that Agent Proxy changes

In S3 and Cloud Storage, avoid repeated slashes in the names of objects that Claude works with. In a request's path, Agent Proxy changes `reports//may.csv` and `reports/./may.csv` to `reports/may.csv`. The request can then read, overwrite, or delete `reports/may.csv` instead of the object that Claude named.

## Authorization servers

| Limit | Value |
| :- | :- |
| **Token endpoint** | A full HTTPS URL of at most 256 characters (current behavior, may change), with an optional path and no port, query, fragment, user name, password, spaces, or special characters. The same host rules as a gateway address apply, and a trailing slash is dropped. |
| Token audience | Your authorization server's issuer identifier as you entered it (an HTTPS URL on the same host as the token endpoint, with the same address rules), or the token endpoint URL exactly when you left the issuer identifier empty. It can't be changed after the server is connected. |
| **Resource** | Optional. An absolute URI with no fragment, at most 256 characters with no spaces (current behavior, may change). |
| **Scope** | Optional. Space-separated scope words with no quotes or backslashes, at most 256 characters in total (current behavior, may change). |
| **Allowed API hosts** | Can include the token endpoint's host only when the endpoint's address has a folder of its own, like `/oauth2` in `https://auth.example.com/oauth2/token`, and you list **Allowed API paths**. |
| **Allowed API paths** | Needed only when an allowed host covers the token endpoint's host. 1 to 32 paths, each starting with `/`, not ending with `/`, at most 256 characters, and not overlapping the token endpoint's folder. A path can't contain spaces, non-English letters, `..`, `//`, a part ending with a dot, or any of `%`, `?`, `#`, `;`, `@`, `+`, or a backslash (current behavior, may change). `*` matches only a literal `*`. |
| **Path prefixes** in the **Edit connection** dialog | Limits the connection to paths that start with one of these prefixes. A prefix can't allow a path outside **Allowed API paths** when those are listed, and `*` matches only a literal `*`. |
| Token exchange | A form-encoded `POST` that doesn't follow redirects and must complete within about 10 seconds (current behavior, may change). |
| Access token reuse | Reused until about five minutes before it expires (for tokens shorter than 10 minutes, until half their lifetime has passed) when `expires_in` is between 5 minutes and 1 day. When `expires_in` is missing or shorter, the token is used for one request. When it is longer than a day, the token isn't cached either, so every request goes to the token endpoint. (Current behavior, may change.) |
| Subject check | Your authorization server performs it; the console has no connection check for token endpoints. The server must accept only your own agents' full subjects, or at minimum check that each token's subject starts with your organization's **Subject prefix**. |
| Endpoint reuse | A registered address can be connected as a gateway or as an authorization server, not both. An authorization server's audience address stays listed in the **Gateways** table after you remove the server, and frees its place among the 5 registered addresses only when you remove it there too. |

## Testing

The console's connection check is the only way to have Anthropic send a token to your gateway before Claude does. There is no way to request a test token for your own use. To test end to end, follow the Verify step on each connection page.

## Related resources

* [Identity token reference](/docs/claude-tag/admins/federated-access/token-reference): claims, issuer, keys, and rotation
* [Connect a gateway](/docs/claude-tag/admins/federated-access/connect-a-gateway)
* [Connect an AWS role](/docs/claude-tag/admins/federated-access/aws)
* [Connect a Google Cloud identity](/docs/claude-tag/admins/federated-access/gcp)
* [Connect an authorization server](/docs/claude-tag/admins/federated-access/authorization-server)
* [Network requirements](/docs/claude-tag/admins/network-requirements): Anthropic's egress range and internet reachability