# Federated agent access
Source: https://claude.com/docs/claude-tag/admins/federated-access/overview

Claude Tag proves its identity to your systems with a short-lived signed token instead of a credential stored in Claude. Learn how the token works and which of the four connection types to use.

> [!NOTE]
>
> Federated connections are managed on the [**Federated agent access**](https://claude.ai/admin-settings/claude-tag/federated-cloud-access) page, under **Claude Tag** in the admin settings sidebar. Connecting a gateway, cloud role, or authorization server needs an organization Owner, or an admin with full Claude Tag management permission.

In Slack channels, Claude Tag acts under its own [agent identity](/docs/claude-tag/concepts/agent-identity) rather than as any person. Federated agent access lets that identity prove itself to your systems with a short-lived, signed identity token instead of a credential you store in Claude.

In the console, you connect your gateway, AWS role, Google Cloud identity, or authorization server under **Federated agent access**, add it to a [bundle](/docs/claude-tag/concepts/glossary#access-bundle), and [apply it to the channels](#manage-federated-connections-on-the-connectors-tab) where Claude should use it. Your cloud or gateway administrator configures that system to trust Anthropic's issuer and to check that each token's subject belongs to your organization, and the system then decides what the agent may do. To confirm the connection works, ask Claude in one of those channels to make a small request, then check its reply and your system's logs.

Federated agent access goes one way: Claude proves who it is to your systems. For your workloads proving who they are to the Claude API, see [Workload Identity Federation](https://platform.claude.com/docs/en/manage-claude/workload-identity-federation) on the Claude Developer Platform.

Your systems can accept the token in one of four ways. The table below says which to choose; the rest of the page explains what the token is and what to have ready.

## Choose a connection type

| Connection type | Who accepts the token | Choose it when |
| :- | :- | :- |
| **Gateway** | A service you run. It verifies the token, maps the agent to permissions, and forwards the request to your internal systems with credentials you hold. | You want one entry point in front of internal APIs. The [sample gateway](https://github.com/anthropics/claude-tag-wif-gateway-sample) is a starting point. |
| **AWS role** | AWS, through an IAM OIDC identity provider. AWS issues temporary credentials for a role whose trust policy names Anthropic's issuer and your organization. | Claude should call AWS APIs under a role you govern with IAM. |
| **Google Cloud identity** | Google Cloud, through a workload identity pool. Google issues an access token for the federated identity, acting as a service account if you name one. | Claude should call Google Cloud APIs under an identity you govern with IAM. |
| **Authorization server** | Your OAuth 2.0 authorization server. It accepts the token as a JWT bearer grant (RFC 7523) and returns an access token for your APIs. | Your APIs are already protected by your own OAuth server and you'd rather issue its tokens than run a gateway. |

In every case the system on your side decides what the agent may do in your systems. Each connection type has its own setup page: [Connect a gateway](/docs/claude-tag/admins/federated-access/connect-a-gateway), [Connect an AWS role](/docs/claude-tag/admins/federated-access/aws), [Connect a Google Cloud identity](/docs/claude-tag/admins/federated-access/gcp), and [Connect an authorization server](/docs/claude-tag/admins/federated-access/authorization-server).

## How it works

1. When a request from Claude's sandbox needs one of your systems, [Agent Proxy](/docs/claude-tag/concepts/agent-identity#agent-proxy) matches it by destination to a federated connection that applies to the channel. If an allowed domain covers the same host, the request [can go out with no token](/docs/claude-tag/admins/federated-access/troubleshooting#requests-from-claude-arrive-with-no-token). Until an admin connects a system in **Federated agent access** and applies the connection to the channel, nothing matches and no token is issued for Claude's requests.
2. Anthropic issues an identity token. The token is a JSON Web Token (JWT) signed by Anthropic and valid for 10 minutes. Its subject names your organization and the agent, in the form `wimse://identity.anthropic.com/org/<your organization ID>/agent/<agent ID>`, and its audience names the destination. Claude reuses a token for a session's requests to the same gateway for about five minutes, or until the gateway answers 401 to it, and a busy session can use many tokens at the same time. The other connection types use a token for one exchange.
3. Your side accepts the token. A gateway verifies it directly. AWS or Google Cloud exchanges it for a short-lived cloud credential. Your authorization server exchanges it for an access token. Agent Proxy attaches the result to Claude's request, or signs the request with it for AWS, and forwards the request.

Whichever system accepts the token checks five things:

* **Signature**, against the public keys Anthropic publishes, and **issuer**. Together these prove Anthropic issued the token.
* **Audience**. This proves the token was issued for the destination it's presented to: your gateway, your authorization server, your Google Cloud provider, or AWS.
* **Expiry**. This proves the token is fresh.
* **Subject**. This is what names your organization. Every Claude Tag organization's tokens come from the same issuer, and every organization's AWS tokens share the same audience, so the first four checks can pass for a token that belongs to someone else. Every connection type therefore requires a subject check. The strongest form accepts only the exact subjects of your own agents. The minimum form requires the subject to start with your **Subject prefix**, `wimse://identity.anthropic.com/org/<your organization ID>/agent/`, including the `/agent/`; a gateway, authorization server, or Google Cloud attribute condition can pin `iss` and `tenant` instead, since `tenant` carries the same organization ID.

The console shows the issuer, the signing-key location, and your **Subject prefix** with copy buttons, and each setup page says where they go. The [identity token reference](/docs/claude-tag/admins/federated-access/token-reference) lists every value and claim and [compares the two forms of the subject check](/docs/claude-tag/admins/federated-access/token-reference#authorize-on-the-subject).

Anthropic stores no long-lived credential for your systems, and each call carries a short-lived signed token, so there is no key of yours to rotate or leak. Anthropic rotates its own signing keys, and the [token reference](/docs/claude-tag/admins/federated-access/token-reference#key-rotation) says how a verifier follows them.

To cut off access, remove the connection in the console. These lifetimes then apply:

| What | How long it lasts |
| :- | :- |
| A removed connection | Claude stops using a removed gateway at once, and a removed cloud role or authorization server within about a minute |
| An identity token already issued | 10 minutes from when it was issued |
| AWS credentials already exchanged | 1 hour, the role session length |
| A Google Cloud credential already exchanged | As long as Google Cloud issued it for |
| An access token from your authorization server | The `expires_in` your server returned |

Anthropic doesn't review your gateway, trust policy, or authorization server. When you connect a gateway, the console offers a connection check that confirms the gateway rejects a token whose subject isn't your organization. The other connection types have no connection check. For an AWS role, **Check trust policy** in the role's row of the **Cloud roles** table checks a trust policy you paste against that connection's token format. The check runs in your browser and doesn't change the connection. You verify the rest yourself with the steps on each setup page.

## Before you begin

* **Federated agent access** appears under **Claude Tag** in the console's left navigation. It's missing for organizations whose compliance configuration excludes federated agent access.
* An organization Owner, or an admin with full Claude Tag management permission, makes the connection in the console.
* Your cloud or gateway administrator configures the system on your side: the gateway operator, your AWS or Google Cloud IAM administrator, or your authorization server's operator. Each setup page lists the values they configure.
* You know which channels, workspaces, or all of Slack Claude should use the connection in. A connection applies wherever its [bundle](/docs/claude-tag/concepts/glossary#access-bundle) applies, within the [limits for channels with guests and Slack Connect channels](/docs/claude-tag/admins/federated-access/limits#channels-with-guests-and-slack-connect-channels). A gateway can also be added to more than one bundle; an AWS role or authorization server is connected in one bundle only.

Federated connections work in Slack channels, where Claude acts under your organization's agent identity. They don't work in one-to-one direct messages from members who have connected a Claude account, which run under [the individual's own account](/docs/claude-tag/concepts/agent-identity#direct-message-channels).

## Manage federated connections on the Connectors tab

After you connect a system, choose where the connection applies. Each connect dialog puts the connection in the bundle you choose or create there.

The connection then also appears as a connector on the **Claude's connectors** tab under **Claude's access** at [`claude.ai/admin-settings/claude-tag`](https://claude.ai/admin-settings/claude-tag), where the tab's search finds it by name or host and its row in the connector's **Access from** table shows its type in the **Credential** column. Manage it from there:

* **Choose where it applies**: a bundle you create in the connect dialog applies nowhere until you choose places. The bundle is listed on the **Bundles** tab, where you add places under **Where it applies** and click **Save changes**. To choose places from the connector's page instead, see [Give Claude access](/docs/claude-tag/admins/add-connections).
* **Edit its allowed hosts**: in the connector's **Access from** table, open the connection's **⋮** menu and choose **Edit** to open the **Edit connection** dialog.
* **Delete it from its bundle**: open the connection's bundle from the **Bundles** tab, and under **What's in it** choose **Remove credential** from the connection's **⋮** menu, then click **Delete** to confirm. The **Set by** column of the connector's **Access from** table names that bundle.

## Related resources

* [How agent identity works](/docs/claude-tag/concepts/agent-identity): the identity these tokens represent, and how Agent Proxy attaches credentials
* [Connect a gateway](/docs/claude-tag/admins/federated-access/connect-a-gateway): verify the token at a service you run
* [Connect an AWS role](/docs/claude-tag/admins/federated-access/aws): the IAM OIDC provider and trust policy
* [Connect a Google Cloud identity](/docs/claude-tag/admins/federated-access/gcp): the workload identity pool, provider, and attribute condition
* [Connect an authorization server](/docs/claude-tag/admins/federated-access/authorization-server): accept the token as a JWT bearer grant
* [Identity token reference](/docs/claude-tag/admins/federated-access/token-reference): every claim, the lifetime, and key rotation
* [Limits](/docs/claude-tag/admins/federated-access/limits): counts, lengths, lifetimes, and unsupported configurations
* [Troubleshoot federated agent access](/docs/claude-tag/admins/federated-access/troubleshooting): console messages, blocked requests, and rejections in your logs