# Identity token reference
Source: https://claude.com/docs/claude-tag/admins/federated-access/token-reference

The claims, issuer, signing keys, lifetime, and subject format of the identity token Claude Tag presents to a gateway, cloud provider, or authorization server.

When Claude calls a system you connected through Federated agent access, it proves who it is with a signed identity token instead of a stored credential. The token is a JSON Web Token (JWT) that names your organization and the agent making the request. A gateway you run receives it in the `Authorization: Bearer` header and verifies it directly. AWS, Google Cloud, or your authorization server receives it in a token exchange and returns one of its own credentials.

This page lists what the token contains so the engineer who configures the verifying side can pin the right values. For setup steps, see [Connect a gateway](/docs/claude-tag/admins/federated-access/connect-a-gateway), [Connect an AWS role](/docs/claude-tag/admins/federated-access/aws), [Connect a Google Cloud identity](/docs/claude-tag/admins/federated-access/gcp), or [Connect an authorization server](/docs/claude-tag/admins/federated-access/authorization-server).

The token is based on the [Workload Authorization Grant draft specification](https://datatracker.ietf.org/doc/draft-carleton-workload-authz-grant/). Where the draft and this page differ, configure your verifier from this page, and always [check the subject](#authorize-on-the-subject), because one issuer serves every Claude Tag organization.

## Issuer and signing keys

| Item | Value |
| :- | :- |
| Issuer (`iss`) | `https://identity.anthropic.com/agents`. Match it exactly, including the `/agents` path. |
| OpenID Connect (OIDC) discovery document | `https://identity.anthropic.com/agents/.well-known/openid-configuration` |
| Signing keys, as a JSON Web Key Set (JWKS) | `https://identity.anthropic.com/agents/jwks.json`, the `jwks_uri` named in the discovery document |
| Signing algorithm | ES256 only. Reject any other `alg`, including `none`. |
| Token type (`typ` header) | A gateway, AWS, and Google Cloud receive `JWT`. An authorization server receives `oauth-wag+jwt` or `JWT` depending on your organization, so accept both. |

Both documents are public and need no authentication to fetch. One issuer serves every Claude Tag organization, so the issuer and signature prove only that Anthropic issued the token. The [subject](#subject), or the `tenant` claim, is what ties a token to your organization.

### Key rotation

Signing keys rotate. If you run the verifier yourself, select the key by the token's `kid` header and refetch the JWKS when you see a `kid` you don't know, before rejecting the token. Most JWKS libraries do this by default. Don't pin a single key. AWS and Google Cloud manage their own key caches.

## Lifetime

| Claim | Value |
| :- | :- |
| `iat` | When the token was issued, in seconds since the Unix epoch |
| `nbf` | 15 seconds before `iat` (current behavior, may change). Libraries check it automatically. |
| `exp` | 10 minutes (600 seconds) after `iat` |
| `jti` | A unique ID for this token |

Allow up to 60 seconds of clock skew when you check `exp`, and treat `exp` as the earliest moment a token may stop working rather than an exact cutoff; cloud providers apply their own grace.

Tokens can't be revoked before they expire. There is no revocation list or introspection endpoint. When you remove a gateway in the console, Claude stops using it at once, and a token issued before the removal stays valid until it expires, within 10 minutes. When you remove a cloud role or authorization server, Claude stops using it within about a minute, and a credential from an earlier exchange stays valid with AWS, Google Cloud, or your server until it expires.

Claude reuses a token for a session's requests to the same gateway for about five minutes, half the token's lifetime, or until the gateway answers 401 to it (current behavior, may change). A busy session can use many tokens at the same time. A gateway therefore sees new `jti` values often, and the same `jti` on many requests, so don't treat a repeated `jti` as a replay. Google Cloud and an authorization server each see a token once per exchange.

## Subject

The `sub` claim names one agent in one organization:

```text theme={null}
wimse://identity.anthropic.com/org/<your organization ID>/agent/<agent ID>
```

* The organization ID starts with `org_` and the agent ID with `cagt_`. Both use only letters, digits, `_`, and `-`, so neither can contain `/` or `:`.
* The **Connect a gateway**, **Connect an AWS role**, **Connect a Google Cloud identity**, and **Connect an authorization server** dialogs show your organization's **Subject prefix**, `wimse://identity.anthropic.com/org/<your organization ID>/agent/`. Every one of your agents' subjects starts with this prefix.
* An agent belongs to one Slack channel, except in cases such as a public channel shared with another workspace in your Enterprise Grid. Deleting and recreating a channel creates a new agent with a new ID.
* When a channel is shared with another workspace in your Enterprise Grid, or stops being shared, the agent ID in its tokens can change. If it does, a rule pinned to the old subject stops matching that channel's tokens, while a rule on your **Subject prefix** alone keeps matching.
* After a public channel is shared inside your Enterprise Grid, other sessions can use its agent ID, such as sessions in other public channels shared the same way. A rule pinned to that agent's subject accepts tokens from all of them.
* You can [find a channel's full subject](#find-the-subject-for-a-channel) on the channel's **Advanced** tab in the console.
* The console's connection check for a gateway presents a token for a reserved test agent in your organization, shown in the **Connect a gateway** dialog as the **Control subject**. Your gateway must answer that token with a 2xx status so the check can pass, and must grant that subject no access. See [Connect a gateway](/docs/claude-tag/admins/federated-access/connect-a-gateway).

The `wimse://` form follows the IETF WIMSE working group's workload identifier specification.

### Find the subject for a channel

An organization Owner, or an admin with full Claude Tag management permission, can copy the full subject that a channel's new sessions use. The agent ID is the part after `/agent/`.

1. Go to [**Claude's access > Channels**](https://claude.ai/admin-settings/claude-tag?access=channels) and open the channel's page. A channel has no page or agent ID until Claude joins it or you [set it up first](/docs/claude-tag/admins/attach-to-scope#set-up-a-channel-before-claude-joins).
2. On the **Advanced** tab, under **Identifiers**, copy **Subject for federated access**.

Some channels, such as a private channel shared across workspaces in your Enterprise Grid, have no subject until their first session. If the page says that the channel has no subject yet, mention `@Claude` in the channel, then reload the page.

> [!WARNING]
>
> Some subjects belong to an agent that several channels share. A rule pinned to one of them also accepts tokens from the other channels. If the page says "Roles that trust this sub value are open to other channels too", the channel's subject is one of them. A subject you read from tokens or logs can be one too, with no such message.

The console doesn't show a subject in cases such as a Slack Connect channel, a group DM, or a direct message from a member without a Claude account. An older thread can also use a different subject from the one shown. For those, read the subject from the tokens you receive or from your cloud provider's logs, and check that it starts with your **Subject prefix** before you add it to a rule.

A code channel (a Slack channel dedicated to one piece of work) can use a different subject from the channel it was started in. Look for its subject on the code channel's own page, or in your logs.

### Authorize on the subject

A token with a valid signature, issuer, audience, and expiry can still belong to another organization, because one issuer serves every Claude Tag organization and every organization's AWS tokens share one audience. Only the subject, or the `tenant` claim, says which organization a token belongs to, so every verifier, trust policy, and attribute condition must check it. Write the check in one of two forms, strongest first:

* **Pin the exact subjects.** Accept only the full subjects of your own agents. This is the strongest form, so use it whenever your use case allows. Before you add a subject you learned from a token or a log, check that it starts with your **Subject prefix**. You update the rule when a Slack channel is deleted and recreated, because the new channel's agent has a new ID. A channel's agent ID can also change when it's [shared with another workspace in your Enterprise Grid](#subject) or stops being shared. If the ID changes, you update the rule. A gateway's list must also include the **Control subject**.
* **Require your organization.** If keeping a list of exact subjects isn't practical, require that `sub` start with your **Subject prefix**, including the `/agent/`, or pin `iss` together with `tenant`, which carries the same organization ID. This is the minimum, and it accepts every agent in your organization, including agents in channels created later.

## Audience

The `aud` claim is a JSON array with one element. Use your library's audience option rather than comparing the raw claim text; some libraries print a one-element array as a bare string.

| Where the token goes | `aud` |
| :- | :- |
| A gateway you connected | The HTTPS address you registered, which the console accepts only as a bare host on the standard port and stores in lowercase, for example `https://gateway.example.com` |
| AWS | `sts.amazonaws.com` |
| Google Cloud | Your workload identity provider's full resource name, for example `//iam.googleapis.com/projects/123456789/locations/global/workloadIdentityPools/claude/providers/agents` |
| An authorization server | Your server's issuer identifier as you entered it when connecting the server (an HTTPS URL on the token endpoint's host), for example `https://auth.example.com`, or the token endpoint URL exactly as registered, for example `https://auth.example.com/oauth2/token`, if you left the issuer identifier empty |

The audience identifies the destination, not your organization; every organization's AWS tokens share `sts.amazonaws.com`. Always check the [subject](#subject) too.

## Claims

These are the claims a token carries.

| Claim | Value |
| :- | :- |
| `iss` | `https://identity.anthropic.com/agents` |
| `sub` | The agent's subject; see [Subject](#subject) |
| `aud` | One-element array; see [Audience](#audience) |
| `iat`, `nbf`, `exp` | Issued-at, not-before, and expiry times; see [Lifetime](#lifetime) |
| `jti` | Unique token ID |
| `tenant` | Your Claude organization ID, the same value as the subject's `org/` segment. Together with `iss`, this is the pair a relying party pins to trust tokens from one organization. Not your cloud or identity provider's tenant ID. |
| `agent_id` | The agent ID, the same value as the subject's `agent/` segment |
| `profile_id` | The ID of the bundle the connection belongs to, starting with `capp_`. Informational. |
| `platform` | `slack`. Present whenever `slack_workspace_id` is. |
| `slack_workspace_id` | The ID of the Slack workspace Claude is acting in. Present when the request came from a Slack workspace your organization owns, except in cases such as a channel shared with another workspace in your Enterprise Grid. |
| `slack_channel_id` | The ID of the Slack channel Claude is acting in. Present whenever `slack_workspace_id` is and Claude is acting in one channel rather than a whole workspace. |

Tokens may carry additional claims Anthropic uses internally for audit; ignore any claim not listed here and never base an authorization decision on it.

Three claim names are reserved and absent from every token: `platform_user_id`, `actor_sub`, and `account_id`. Don't write a rule that depends on them. An absent claim is omitted from the token, never sent empty.

Anthropic sends the token only to the destinations you connect in **Federated agent access**. When the request comes from Slack, the `slack_workspace_id` and `slack_channel_id` claims can carry your Slack workspace and channel IDs to that destination along with your organization and agent IDs.

Authorize on `sub`, as described under [Authorize on the subject](#authorize-on-the-subject). A gateway or authorization server, which can read every claim, can use `tenant` and `agent_id` instead, because they repeat the subject's two parts. An AWS trust policy matches on `sub` and `aud` only; a Google Cloud attribute condition can read `sub` or `tenant`. The token carries no claim that names the person behind the request, and no `groups`, `roles`, or `scope` claims. A rule that needs `slack_workspace_id` or `slack_channel_id` should refuse a token that lacks them.

> [!NOTE]
>
> Anthropic may add claims to the token. A verifier must ignore claims it doesn't recognize and must never depend on a claim not listed here being present.

### Example payload

The decoded payload of a token sent to a gateway registered as `https://gateway.example.com`, for a request from a Slack channel, with made-up IDs. Opaque claims are left out.

```json theme={null}
{
  "iss": "https://identity.anthropic.com/agents",
  "sub": "wimse://identity.anthropic.com/org/org_01Hx7rQkPzT9sN3mVbJw2eYd/agent/cagt_01Mz4kVnXr8TqWb2pLsJ7hYe",
  "aud": ["https://gateway.example.com"],
  "iat": 1756600000,
  "nbf": 1756599985,
  "exp": 1756600600,
  "jti": "MX4KT2R7WBH5QZ3NDJ6PVA25FC",
  "tenant": "org_01Hx7rQkPzT9sN3mVbJw2eYd",
  "agent_id": "cagt_01Mz4kVnXr8TqWb2pLsJ7hYe",
  "profile_id": "capp_01Qw9tHnKj5Rz3mXb7PvL2cY",
  "platform": "slack",
  "slack_workspace_id": "T01HX7RQKPZT",
  "slack_channel_id": "C01MZ4KVNXRT"
}
```

## Verify a token

Use a maintained JWT or OIDC library for your language and confirm it performs all five checks. Most libraries check issuer and audience only when configured to.

1. **Signature**: verified against a key from the JWKS, ES256 only.
2. **Issuer**: exactly `https://identity.anthropic.com/agents`.
3. **Audience**: the value registered for your gateway, cloud provider, or authorization server.
4. **Expiry**: `exp` is in the future, allowing up to 60 seconds of clock skew.
5. **Subject**: `sub` is one of your own agents' full subjects, or at minimum starts with your organization's **Subject prefix** (or `tenant` is your organization ID). Libraries don't do this one for you.

Reject the token if any check fails, and answer with a generic 401 that doesn't echo the token.

To read a captured token's claims while debugging, decode its middle segment. JWT payloads are base64url-encoded, so a plain `base64 -d` often fails:

```bash theme={null}
python3 -c 'import base64,json,sys; p=sys.argv[1].split(".")[1]; print(json.dumps(json.loads(base64.urlsafe_b64decode(p + "=" * (-len(p) % 4))), indent=2))' "$TOKEN"
```

Decoding doesn't verify anything. Log the subject and your decision, never the token itself.

## Related resources

* [Connect a gateway](/docs/claude-tag/admins/federated-access/connect-a-gateway): verify the token yourself at a service you run
* [Connect an AWS role](/docs/claude-tag/admins/federated-access/aws): the trust policy that pins these values
* [Connect a Google Cloud identity](/docs/claude-tag/admins/federated-access/gcp): the attribute condition that pins these values
* [Connect an authorization server](/docs/claude-tag/admins/federated-access/authorization-server): accept the token as a JWT bearer grant
* [Limits](/docs/claude-tag/admins/federated-access/limits): lengths, counts, and lifetimes in one place
* [Sample gateway](https://github.com/anthropics/claude-tag-wif-gateway-sample): a Python gateway that verifies the token and pins subjects exactly or by organization, with offline tests