# Troubleshoot federated agent access
Source: https://claude.com/docs/claude-tag/admins/federated-access/troubleshooting

Errors from Claude Tag's federated agent access and what fixes each: console dialog messages, requests Claude reports as blocked or failed, and rejections your gateway, AWS, Google Cloud, or authorization server records.

> [!NOTE]
>
> Federated connections are managed on the [**Federated agent access**](https://claude.ai/admin-settings/claude-tag/federated-cloud-access) page, under **Claude Tag** in the admin settings sidebar. Changing them needs an organization Owner, or an admin with full Claude Tag management permission.

This page covers what goes wrong after you connect a gateway, AWS role, Google Cloud identity, or authorization server through **Federated agent access**. It's organized by where the problem shows up: a message in a console dialog, an error Claude reports in the thread, or a rejection in your own logs. The token terms used below are explained on the [identity token reference](/docs/claude-tag/admins/federated-access/token-reference).

First confirm two things that have nothing to do with federation:

* The connection applies to the channel, as [Manage federated connections on the Connectors tab](/docs/claude-tag/admins/federated-access/overview#manage-federated-connections-on-the-connectors-tab) describes. For a gateway, the scope's custom instructions also [name the gateway's address](/docs/claude-tag/admins/federated-access/connect-a-gateway#let-agents-reach-the-gateway), so Claude knows the gateway exists.
* You tested in a new thread. A thread already running isn't told about a connection added after it started; ask Claude for the service by name, or send [`@Claude !restart`](/docs/claude-tag/users/commands#restart-a-stuck-or-wrong-context-session) in that thread.

If Claude reports that a host isn't allowed before any request is sent, see [Claude says a host isn't allowed](/docs/claude-tag/admins/troubleshooting#claude-says-a-host-isn%E2%80%99t-allowed-or-it-can%E2%80%99t-reach-the-internet).

## Messages in the console

Most dialog messages say what to do. The table adds what the message doesn't. The one message that needs more, "The check didn't pass", has its own entry below the table, followed by what removing and reconnecting a gateway does.

| Message | What it means | Do this |
| :- | :- | :- |
| "The check can't run right now. Try again later, or skip the check and record why." | Anthropic couldn't produce the test tokens for the connection check. The problem is on Anthropic's side, not your gateway's. | Wait a few minutes and click **Run check and connect** again. If the message persists, select the **Skip the check** option, enter a **Reason for skipping**, and click **Connect without the check**; remove and reconnect the gateway later to record a passed check. |
| "Too many checks in a short time." followed by how long to wait | Your organization ran the connection check too many times in quick succession. The limit counts every admin in the organization. Entering an address that is already registered runs the check again and counts too, unless the **Skip the check** option is selected. | Wait the time the message names. To add an existing gateway to a bundle, click **Add to bundle** (**Add to another bundle** on a row already in one) in the **Gateways** table instead of entering its address again. |
| "Too many attempts in a short time." in the **Connect an authorization server** dialog | A general request limit, not the connection check; registering a token endpoint never runs the check. | Wait the time the message names and try again. |
| "Connecting a gateway needs full Claude Tag management permission. Ask an organization owner." or "This needs full Claude Tag management permission. Ask an organization owner." | Your account can't change federated connections. Channel managers, and admins whose Claude Tag permission covers specific channels only, can't connect a gateway, cloud role, or authorization server. | Ask an organization Owner, or an admin with full Claude Tag management permission, to make the connection from their own account. |
| A dialog message containing "isn't enabled for your organization yet", or **Federated agent access** is missing under **Claude Tag** in the left navigation | Federated agent access isn't available to organizations whose compliance configuration excludes it. The navigation item is also hidden from channel managers and from admins whose Claude Tag permission covers specific channels only, because connecting a system needs full Claude Tag management permission. | Ask an organization Owner, or an admin with full Claude Tag management permission, to open the page. If it's missing for them too, your organization's compliance configuration excludes the feature. |
| "This organization has reached its limit of 5 gateways. Remove one to connect another." or, in the **Connect an authorization server** dialog, "…limit of 5 registered gateways, which includes token endpoints." | An organization can register 5 addresses. An authorization server's audience address, its **Issuer URL** value or its token endpoint, is also registered as a gateway, so it counts toward the same 5 and appears in the **Gateways** table marked "Used by a connected authorization server. Manage it from the Authorization servers section." An address is either a gateway or a token endpoint in your organization, not both. | In the **Gateways** table, click **Remove** in the row of a gateway you no longer use. To free an authorization server's row, click **Remove** in the server's row of the **Authorization servers** table first, then remove its address from the **Gateways** table. See [Removing and reconnecting a gateway](#removing-and-reconnecting-a-gateway). |
| "This gateway is already registered. Close this dialog and pick it from the list to add it to a bundle." | The address is already registered in your organization, and the dialog couldn't load its row to continue. This message is rare: entering a registered address normally runs the connection check again without changing the stored result, then moves on to the bundle step. | Click **Cancel**, then click **Add to bundle** (**Add to another bundle** on a row already in one) in the gateway's row of the **Gateways** table. |
| "This role is already connected in the bundle `<bundle>`." or "This token endpoint is already connected in the bundle `<bundle>`." | An AWS role or token endpoint can be connected in only one bundle, and this one already is. | To use the connection in more channels, apply that bundle in more places instead. To move a role, delete the connection from its bundle, as [Manage federated connections on the Connectors tab](/docs/claude-tag/admins/federated-access/overview#manage-federated-connections-on-the-connectors-tab) describes. Then connect it again from its own dialog and pick the new bundle. To move a token endpoint, follow [Change the allowed API paths or scope](/docs/claude-tag/admins/federated-access/authorization-server#change-the-allowed-api-paths-or-scope) and choose the new bundle. |
| "`<name>` already covers `<host>` in this bundle, so Claude would never use this connection for the hosts they share. Change the hosts or choose another bundle." in the **Connect a Google Cloud identity** dialog | Another Google Cloud connection in the bundle you chose already has that host under **Allowed hosts**, whatever its provider or service account. Claude uses the first connection in a bundle whose hosts match a request, so the new connection would never be used for the shared host. A wildcard such as `*.googleapis.com` covers every subdomain but not `googleapis.com` itself. The dialog won't connect until the overlap is gone. | Remove the shared host from the new connection's **Allowed Google hosts**, or choose another bundle. To give the host to the new connection instead, first narrow the existing one's **Allowed hosts** in its **Edit connection** dialog, as [Manage federated connections on the Connectors tab](/docs/claude-tag/admins/federated-access/overview#manage-federated-connections-on-the-connectors-tab) describes. |
| "Couldn't connect the gateway. Try again.", "Couldn't add the gateway to the bundle.", "Couldn't connect the role. Try again.", "Couldn't connect the identity. Try again.", "Couldn't register the authorization server. Try again.", or "Couldn't connect the authorization server. Try again." | The request failed for a reason the dialog doesn't name, most often a temporary one. | Try once more. If the message persists, contact your Anthropic account team with the details under [Contact Anthropic](#contact-anthropic). |
| "The issuer URL must be an https URL on the same host as the token endpoint. Leave it empty to use the token endpoint as the audience." in the **Connect an authorization server** dialog | The **Issuer URL** value must be an HTTPS URL on the same host as the token endpoint, or empty. The token is only ever presented to that server, so its audience must name that server. | Enter the issuer identifier your authorization server uses, on the token endpoint's host, or clear the field to use the token endpoint as the audience. |
| "This token endpoint is already connected. Manage it from the Authorization servers section." in the **Connect an authorization server** dialog | An authorization server with this token endpoint is already connected in one of your organization's bundles, and a server can be connected only once. The dialog checks this before it registers anything. | To use the server in more channels, apply its bundle in more places. To connect it again, follow [Change the allowed API paths or scope](/docs/claude-tag/admins/federated-access/authorization-server#change-the-allowed-api-paths-or-scope). |
| "That address is already connected as a gateway. Enter your authorization server's own addresses, or remove the gateway first." in the **Connect an authorization server** dialog | The token endpoint, or the **Issuer URL** value, is the address of a gateway connected in one of your organization's bundles. One address can't be both, because a token sent to the gateway could be replayed to the server as a grant. | Enter the token endpoint and issuer identifier your authorization server publishes. To use that address for the server instead, remove the gateway first: delete the gateway's connection from its bundle, as [Manage federated connections on the Connectors tab](/docs/claude-tag/admins/federated-access/overview#manage-federated-connections-on-the-connectors-tab) describes. Then, in the **Gateways** table under **Federated agent access**, click **Remove** in the gateway's row. |
| "That address is registered by a connected authorization server. Enter your gateway's address, or remove the server first." in the **Connect a gateway** dialog | The address you entered is a connected authorization server's token endpoint or audience, for example a server whose **Issuer URL** is the bare host `https://auth.example.com`. One address can't be both, because a token sent to the gateway could be replayed to that server as a grant. | Enter the host your gateway answers on. To use that address for a gateway instead, remove the server first: in the **Authorization servers** table, click **Remove** in the server's row. |
| "That address is already a connected authorization server's audience. Enter this server's own issuer URL." in the **Connect an authorization server** dialog | The **Issuer URL** value (or the token endpoint, when **Issuer URL** is empty) is already another connected authorization server's audience or token endpoint. Two servers can't share an audience, because a token minted for one would be valid at the other. | In the **Issuer URL** field, enter the issuer identifier this server publishes. If the other server holds this identifier by mistake, [remove that server and connect it again](/docs/claude-tag/admins/federated-access/authorization-server#change-the-allowed-api-paths-or-scope), entering its own issuer URL instead of its old audience. |
| "The address is too long. Issuer URLs have at most 256 characters." under the **Issuer URL** field of the **Connect an authorization server** dialog | The **Issuer URL** field accepts at most 256 characters, the same limit as the **Token endpoint** field. | Check that the field holds only the issuer identifier, for example `https://auth.example.com`, and not a longer value pasted by mistake. |
| "Couldn't check the addresses against your gateways and servers. Close this dialog and try again." in the **Connect an authorization server** dialog, or "Couldn't check the address against your authorization servers. Close this dialog and try again." in the **Connect a gateway** dialog | Before it registers an address, each dialog loads your organization's existing connections to check that the address doesn't clash with a connected gateway or authorization server. That list didn't load, and the dialog doesn't register an address it couldn't check. | Close the dialog and open it again. If the message persists, reload the page, then contact your Anthropic account team with the details under [Contact Anthropic](#contact-anthropic). |
| An address-field message such as "Enter only the host, like [https://gateway.example.com](https://gateway.example.com), with no path, port or trailing slash.", "Enter a host name, not an IP address.", "That is an Anthropic address. Enter your own gateway's host name.", "That host name only works inside a private network. Enter a host name that is reachable from the internet.", or "That host is reserved for cloud token exchange. Enter your own gateway's host name." | A gateway address is an HTTPS host only, with a domain name of at least two labels. A token endpoint may have a path, but no port, query, fragment, or sign-in details. Neither can be an IP address, a private-network name, an Anthropic-owned host, or a host cloud providers use for token exchange. | Enter the public address the service answers on, for example `https://gateway.example.com` or `https://auth.example.com/oauth2/token`. The console can't register a private address even with the check skipped. |

### The check didn't pass

**What you see**

The **Connect a gateway** dialog shows "The check didn't pass. Claude couldn't reach the gateway, or the gateway didn't reject a token whose subject isn't your organization while accepting one that is. Fix the gateway and run the check again. Skip the check only if the gateway can't be reached from the internet yet or can't accept the test token yet. If the gateway might accept tokens for a subject outside your organization, fix it before you connect it."

**What it means**

The connection check sent two requests to your gateway and didn't get the two answers it needs. The gateway must reject a token whose subject isn't your organization, and it must accept a token for your **Control subject**. The console shows this one message for every failed check, so it doesn't say which request failed. If this was a new address, nothing was registered.

**How to resolve**

The check sends an empty `POST` to the address itself, with nothing added after the host, twice. Work through the causes in order.

| Check | What to do |
| :- | :- |
| Claude can reach the address from the internet over HTTPS | Confirm the host resolves publicly, the TLS certificate is valid, and the gateway isn't behind a VPN. |
| An empty `POST` to the address itself is answered directly | The check doesn't follow redirects, and any status other than the two expected ones fails it, including a 503 from a gateway that couldn't fetch the signing keys. |
| The token whose subject isn't your organization gets 401 or 403 | If the gateway answered 2xx, the subject check is missing or wrong. |
| The token for the **Control subject** gets 2xx | A gateway that rejects every token is usually missing the control subject, or has a wrong issuer, audience, or key setting. With the sample gateway, add the **Control subject** as a `principals` entry with `allowed_services: []` in `config.yaml`. |

A 503 from the gateway usually means it can't reach `https://identity.anthropic.com` to fetch the keys. For a gateway that rejects every token, [Your gateway rejects every token](#your-gateway-rejects-every-token) lists each setting to compare. If you deployed [Anthropic's sample gateway](https://github.com/anthropics/claude-tag-wif-gateway-sample), its `config.yaml` must carry your real organization ID in the control-subject entry.

Skip the check only if the gateway can't be reached from the internet yet or can't accept a token for your **Control subject** yet. If the gateway might accept tokens for a subject outside your organization, fix it before you connect it. To skip the check, select the **Skip the check** option, enter a **Reason for skipping**, and click **Connect without the check**. To run the check later, remove the gateway and connect it again; see [Removing and reconnecting a gateway](#removing-and-reconnecting-a-gateway).

### Removing and reconnecting a gateway

In the **Gateways** table, click **Remove** in the gateway's row and confirm with **Remove gateway**. Claude stops using the gateway at once. A connection that used the gateway stays in its bundle but stops working, and Claude reports [request blocked: this credential's audience isn't registered as a gateway for this organization](#request-blocked-this-credential%E2%80%99s-audience-isn%E2%80%99t-registered-as-a-gateway-for-this-organization) until the gateway is registered again.

To reconnect, click **Connect a gateway** in the **Gateways** section and enter the same address. Registering the address restores the existing connection, which is still in the bundle; the bundle step then offers only bundles the gateway isn't in.

## Errors Claude reports in the thread

When a request can't be sent with a federated credential, it fails with an HTTP status and a one-line reason, which Claude usually quotes. Reasons with HTTP 403 and 502 can name the connection in parentheses, for example `("gateway.example.com")`, except in cases such as a channel where Claude has [channel-only access](/docs/claude-tag/admins/restrict-access#how-channel-only-works). The two 503 reasons don't name the connection.

Messages that begin "request blocked" come with HTTP 403. The request was refused on purpose, and retrying won't help. A 503 is temporary. A 502 that begins "injection failed" usually means AWS, Google Cloud, or your authorization server refused the token exchange. A response from your gateway or from the cloud API itself reaches Claude as is, so those show as whatever status the other side returned.

### request blocked: federated connections work only in agent sessions

**What you see**

Claude's request got HTTP 403 with a reason that starts with `request blocked: federated connections work only in agent sessions`, or with `request blocked: this credential only works in channel sessions, not personal ones`, which means the same thing.

**What it means**

Federated connections work only in agent sessions, such as a Slack channel, where Claude acts under your organization's [agent identity](/docs/claude-tag/concepts/agent-identity). The request came from a personal session, such as a [direct message](/docs/claude-tag/concepts/agent-identity#direct-message-channels) with `@Claude`. A personal session runs under a person's own account and has no agent identity for the token to name.

**How to resolve**

Use the connection from a channel where it applies. No setting enables federated connections in personal sessions.

### A connection fails in a channel with guests or a Slack Connect channel

**What you see**

In a channel that includes a Slack guest, or is shared with another company or across workspaces in your Enterprise Grid, Claude's request got an error such as one of these:

* HTTP 502 with the reason `injection failed: this connection isn't available in this channel`
* HTTP 502 with a reason that includes `no identity token was issued`
* HTTP 403 with the reason `denied by policy: proxy-supplied org credentials, header values, and re-routing are not available to channel-scoped sessions`
* HTTP 403 with a reason that begins `request blocked: no rule`

**What it means**

Claude can't use the connection in this channel, for a reason such as one of these:

* **Where the bundle is attached**: for example, a [channel rule](/docs/claude-tag/admins/attach-to-scope#attach-a-bundle-to-channels-by-name) alone isn't enough in these channels.
* **Channel only in a channel shared across workspaces**: [channel-only access](/docs/claude-tag/admins/restrict-access#how-channel-only-works) applies there even with no guest. A channel created at the Enterprise Grid organization level counts as shared across workspaces, even if it appears in only one.
* **The request came from a routine**: with a guest under **Channel only**, or in Slack Connect, a [routine](/docs/claude-tag/concepts/glossary#routine) can be refused even when the bundle is attached directly to the channel.

The `no rule` reason also appears when [the host isn't allowed](/docs/claude-tag/admins/troubleshooting#claude-says-a-host-isn%E2%80%99t-allowed-or-it-can%E2%80%99t-reach-the-internet).

**How to resolve**

If the guests or the other company's people should be able to have Claude use everything in the bundle, attach it as [Channels with guests and Slack Connect channels](/docs/claude-tag/admins/federated-access/limits#channels-with-guests-and-slack-connect-channels) describes, then ask again in a new thread. If they shouldn't, or if Claude can't use federated connections in that channel, ask from a channel that has no guests and isn't shared. If a routine is still refused, set it up in such a channel, and attach the bundle directly to that channel.

### request blocked: this credential's audience isn't registered as a gateway for this organization

**What you see**

Claude's request got HTTP 403 with this reason.

**What it means**

The gateway was removed from the **Gateways** table, but its connection is still in a bundle. Claude can't get a token for an address that isn't registered.

**How to resolve**

To keep the gateway, register the same address again; see [Removing and reconnecting a gateway](#removing-and-reconnecting-a-gateway). To drop it, delete the connection from its bundle, as [Manage federated connections on the Connectors tab](/docs/claude-tag/admins/federated-access/overview#manage-federated-connections-on-the-connectors-tab) describes.

### Claude says Google credentials are not enabled for this organization

**What you see**

Claude's request got HTTP 403 with the reason "request blocked: Google (gcp) credentials aren't enabled for this organization".

**What it means**

A Google Cloud identity is connected in a bundle, but Google Cloud federation is off for your organization.

**How to resolve**

Contact your Anthropic account team with the details under [Contact Anthropic](#contact-anthropic).

### Claude says a Google credential-minting endpoint was refused

**What you see**

Claude's request got HTTP 403 with the reason "request blocked: this credential has restrict_credential_minting set, so Google's credential-minting endpoints are refused".

**What it means**

The Google Cloud identity was connected with **Block requests that mint new credentials** selected, and Claude sent a request that [the block refuses](/docs/claude-tag/admins/federated-access/limits#what-the-credential-minting-block-refuses), such as one that creates keys, tokens, or other credentials.

**How to resolve**

If Claude doesn't need the request, you don't have to change anything. If Claude needs it, and it doesn't create or read credentials or change who has access, ask Claude to send it [in a form that the block allows](/docs/claude-tag/admins/federated-access/limits#what-the-credential-minting-block-refuses), such as separate calls instead of a batch, or REST instead of gRPC.

If Claude needs any other call that the block refuses, review the identity's IAM permissions first, because the block is a safeguard on top of IAM and not a replacement for it. The setting is chosen when the identity is connected, so in the **Cloud roles** table, click **Remove** in the identity's row, and connect the identity again with the **Block requests that mint new credentials** checkbox cleared.

### Claude says a POST with a form body was refused

**What you see**

Claude's request got HTTP 403 with a reason that begins "request blocked: this credential has restrict_credential_minting set, so a POST with a form body is refused".

**What it means**

The Google Cloud identity was connected with **Block requests that mint new credentials** selected, and Claude sent a `POST` labeled as a form. `curl -d` does that unless the command sets another `Content-Type`.

**How to resolve**

Ask Claude to send the body as JSON with the header `Content-Type: application/json`, or with the body's real content type.

If a web page that Claude opened sends the request, and Claude doesn't need the Google Cloud identity on the request's host, you can allow that host without a credential.

> [!WARNING]
>
> On a [shared host](/docs/claude-tag/admins/federated-access/limits#shared-cloud-hosts) whose paths don't name your own bucket or project, this lets Claude send data to other Google customers' projects, and path patterns can't prevent it.

1. In the connection's [**Edit connection** dialog](/docs/claude-tag/admins/federated-access/overview#manage-federated-connections-on-the-connectors-tab), remove the host from **Allowed hosts**. If a wildcard such as `*.googleapis.com` covers the host, replace the wildcard with the hosts where Claude needs the identity. If no host would remain, remove the connection instead. Do the same for every other connection and connector in the channel that covers the host.
2. [Add the host as an allowed domain](/docs/claude-tag/admins/add-connections#add-a-domain). A new entry is **Read-only**, so set these under **Advanced** before you click **Add**:
   * **Methods**: select **Custom**, and choose `POST` and the other methods that Claude needs on that host.
   * **Paths**: for a [shared host](/docs/claude-tag/admins/federated-access/limits#shared-cloud-hosts) such as `storage.googleapis.com`, fill in **Path patterns (optional)** with the start of each path that Claude needs, as in `^/example-bucket/`. The entry's limits apply even when the channel's [environment](/docs/claude-tag/concepts/glossary#environment) allows the host.

### request blocked: this Google credential only works for requests to Google API hosts

**What you see**

Claude's request got HTTP 403 with this reason.

**What it means**

Claude tried to send a Google Cloud credential to a host Google doesn't serve. The credential is attached only to `googleapis.com`, its subdomains, and subdomains of `clients6.google.com`.

**How to resolve**

If the target is a Google API, check the host Claude used. If it isn't, the request needs a different connection.

### request blocked: this credential's allowed hosts include its own token endpoint

**What you see**

Claude's request got HTTP 403 with the reason "request blocked: this credential's allowed hosts include its own token endpoint; an admin must remove the token endpoint's host from the allowed hosts".

**What it means**

The authorization server connection's allowed hosts cover the token endpoint's own host, for example through a wildcard such as `*.example.com` that covers `auth.example.com`, and the connection lists no allowed API paths. The connect dialog accepts such hosts only when you also list **Allowed API paths**, so the message isn't expected; the same rule is checked again on every request. The access token your server returns must never be sent back to the server that issued it, so every request with this connection is refused until an admin fixes it.

**How to resolve**

Open the connection's **Edit connection** dialog, as [Manage federated connections on the Connectors tab](/docs/claude-tag/admins/federated-access/overview#manage-federated-connections-on-the-connectors-tab) describes, and set **Allowed hosts** to only the APIs Claude calls with the returned token, for example `api.example.com`, with no wildcard that covers the token endpoint's host. If the API and the token endpoint share a host, use a different host for one of them, or [remove the server and connect it again](/docs/claude-tag/admins/federated-access/authorization-server#change-the-allowed-api-paths-or-scope) with **Allowed API paths** listed.

### request blocked: this credential lists allowed API paths

**What you see**

Claude's request got HTTP 403 with the reason "request blocked: this credential lists allowed API paths, and this path is not under one of them or could not be read safely".

**What it means**

The request's path isn't under any of the authorization server connection's **Allowed API paths**, or contains something that [**Allowed API paths** can't contain](/docs/claude-tag/admins/federated-access/limits#authorization-servers). Capitalization must match, and `*` matches only a literal `*`, so a listed path of `/*` doesn't cover `/graphql`.

**How to resolve**

Compare the path Claude used with the **Allowed API paths** in your own records.

* **Claude used the wrong path**: have Claude use one under a listed path.
* **Claude needs a path that isn't listed**: [change the allowed API paths](/docs/claude-tag/admins/federated-access/authorization-server#change-the-allowed-api-paths-or-scope). Changing **Path prefixes** in the **Edit connection** dialog doesn't add the path.
* **The path contains something that can't be listed, or is in the token endpoint's folder**: have Claude use another path, or put the API on a different host and [connect the server again](/docs/claude-tag/admins/federated-access/authorization-server#change-the-allowed-api-paths-or-scope) with **Allowed API hosts** that don't cover the token endpoint's host.

### credential injection temporarily unavailable; retry the request

**What you see**

Claude's request got HTTP 503 with this reason, or with "injection capacity exceeded; retry the request".

**What it means**

Something was briefly unavailable. Anthropic's identity service, your cloud provider's token exchange, or your authorization server answered with a server error (5xx) or 429, or timed out, or a failure moments earlier is still being backed off. Your organization can also have reached its [limit on new identity tokens](/docs/claude-tag/admins/federated-access/limits#identity-token).

**How to resolve**

Ask Claude to retry after a minute. If one connection keeps failing this way, check that your authorization server or cloud provider is reachable and healthy, then contact your Anthropic account team with the details under [Contact Anthropic](#contact-anthropic).

### injection failed

**What you see**

Claude's request got HTTP 502 with a reason that begins `injection failed ("<connection name>")`. The reason can end there, or go on to say that the sign-in was refused, that no identity token was issued, or that the connection isn't available in this channel. The name can be missing, for example in a channel where Claude has [channel-only access](/docs/claude-tag/admins/restrict-access#how-channel-only-works).

For an AWS connection whose reason is about the hostname, a public AWS page, the size of the body, or chunked signing, see [An AWS request fails after a successful sign-in](#an-aws-request-fails-after-a-successful-sign-in) instead.

**What it means**

Most often, the system Claude's identity token was presented to refused the exchange. AWS refused `AssumeRoleWithWebIdentity`, Google Cloud's token exchange refused the token, or your authorization server answered the grant with an error. If the reason says that the sign-in was refused, one of these refusals is the cause. The reason doesn't say why the exchange was refused, but your own logs can.

**How to resolve**

If the reason says that no identity token was issued or that the connection isn't available in this channel, do what the reason says, or check [where the connection applies](/docs/claude-tag/admins/federated-access/overview#manage-federated-connections-on-the-connectors-tab). For either reason in a channel that has guests or is shared, see [A connection fails in a channel with guests or a Slack Connect channel](#a-connection-fails-in-a-channel-with-guests-or-a-slack-connect-channel). For other reasons, if the connection works in other channels, first check that [your rule allows this channel's agent](#a-connection-works-in-one-channel-but-not-in-a-new-one).

Look up the refusal where it happened and fix the configuration it names.

| Connection | Where to look | Entry |
| :- | :- | :- |
| AWS role | CloudTrail, the `AssumeRoleWithWebIdentity` event for the role, in the US East (N. Virginia) region or a multi-region trail | [AWS refuses AssumeRoleWithWebIdentity](#aws-refuses-assumerolewithwebidentity) if the event failed, or if the reason says that the sign-in was refused, even when you find no event. Otherwise, [An AWS request fails after a successful sign-in](#an-aws-request-fails-after-a-successful-sign-in) if the event succeeded, or there is no new event. |
| Google Cloud identity | Cloud Audit Logs, the Security Token Service API entry for the token exchange and, if you named a service account, the IAM Service Account Credentials API entry. If you use VPC Service Controls, also check the Policy Denied audit log. | [Google Cloud refuses the token exchange](#google-cloud-refuses-the-token-exchange) |
| Authorization server | Your server's log for the `POST` to the token endpoint | [Your authorization server rejects the grant](#your-authorization-server-rejects-the-grant) |

Allow for log delivery delay before concluding there was no attempt. For an AWS role, unless the reason says that the sign-in was refused, no new event can also mean Claude reused credentials from an earlier sign-in. See [An AWS request fails after a successful sign-in](#an-aws-request-fails-after-a-successful-sign-in). For a Google Cloud identity, no entry can also mean that Google refused the exchange without logging it. See [Google Cloud refuses the token exchange](#google-cloud-refuses-the-token-exchange). Otherwise, if your logs show no attempt at the time of the request and the reason doesn't say that the sign-in was refused, the token wasn't issued. [Contact Anthropic](#contact-anthropic) with the details listed there. If your gateway refuses the token, its own response reaches Claude, so Claude reports the status your gateway returned, usually 401 or 403; see [Your gateway rejects every token](#your-gateway-rejects-every-token).

### A connection works in one channel but not in a new one

**What you see**

In the new channel, Claude reports [injection failed](#injection-failed) for an AWS role, Google Cloud identity, or authorization server, or a 401 or 403 from your gateway or a Google API. The same request works in another channel.

**What it means**

If your trust policy, attribute condition, IAM grant, VPC Service Controls rule, gateway, or authorization server lists exact [subjects](/docs/claude-tag/admins/federated-access/token-reference#subject), it refuses each new agent until you add that agent's subject. A new channel gets its own agent, except in cases such as a public channel shared across workspaces in your Enterprise Grid. Each group DM also gets its own agent, and so does each [direct message from a member without a Claude account](/docs/claude-tag/admins/restrict-access#direct-messages-from-members-without-a-claude-account).

**How to resolve**

Before you add a subject to any rule, check that it starts with your [**Subject prefix**](/docs/claude-tag/admins/federated-access/token-reference#subject), `wimse://identity.anthropic.com/org/<your organization ID>/agent/`, and don't add one that fails this check.

If your logs or the error show that the request carried no token, see [Requests from Claude arrive with no token](#requests-from-claude-arrive-with-no-token).

Otherwise, if Claude should use the connection there, [find the new agent's full subject and add it to each rule that lists agents](#your-gateway-trust-policy-or-iam-binding-pins-a-full-agent-subject), then ask Claude to retry. For an AWS role or Google Cloud identity, look for the subject in the CloudTrail or Cloud Audit Logs entry for the sign-in. Google keeps those logs off by default, so [turn on Data Access audit logs for the Security Token Service API and the API that Claude calls](/docs/claude-tag/admins/federated-access/gcp#verify-the-connection) and have Claude send the request again. If you still can't find the subject, [contact Anthropic](#contact-anthropic).

> [!WARNING]
>
> After a public channel is shared inside your Enterprise Grid, [other sessions can use its agent ID](/docs/claude-tag/admins/federated-access/token-reference#subject), such as sessions in other public channels shared the same way. A rule pinned to that agent's subject accepts tokens from all of them.

If the reason says that no identity token was issued or that the connection isn't available in this channel, or your rule doesn't list exact subjects, check instead that the [connection applies to the new channel](/docs/claude-tag/admins/federated-access/overview#manage-federated-connections-on-the-connectors-tab). If the channel has guests or is shared, also see [A connection fails in a channel with guests or a Slack Connect channel](#a-connection-fails-in-a-channel-with-guests-or-a-slack-connect-channel). If the connection applies and Claude still gets a 401 or 403, check whether [Claude's requests arrive with no token](#requests-from-claude-arrive-with-no-token).

### An AWS request fails after a successful sign-in

**What you see**

Claude's request to an AWS service got HTTP 502 with a reason that begins `injection failed ("<connection name>")`. The name can be missing, for example in a channel where Claude has [channel-only access](/docs/claude-tag/admins/restrict-access#how-channel-only-works). CloudTrail shows that the role's `AssumeRoleWithWebIdentity` event succeeded, or shows no new event because Claude was reusing credentials from an earlier sign-in. Other kinds of request with the same connection may still work. The failure repeats for one kind of request, for example every call to one host or every upload to S3.

**What it means**

The sign-in worked, but [Agent Proxy](/docs/claude-tag/concepts/agent-identity#agent-proxy) couldn't sign the request with the role's credentials, so it never left for AWS. The rest of the reason says which of these applies:

* **A hostname with no usable region.** Agent Proxy reads the AWS service and signing region from the hostname, so the region must be the last label before `amazonaws.com`, as in `service.region.amazonaws.com`, `my-bucket.s3.us-east-1.amazonaws.com`, or `api.ecr.us-east-1.amazonaws.com`. The [AWS SigV4 credential](/docs/claude-tag/admins/connections/custom#aws-sigv4) section lists the hostname forms Agent Proxy signs, including the services it signs with no region.
* **A public AWS page.** `awscli.amazonaws.com`, `ip-ranges.amazonaws.com`, and `checkip.amazonaws.com` take no AWS credential, and Agent Proxy can't sign requests to them. Those requests fail when the connection's **Allowed hosts** cover them, as `*.amazonaws.com` does. The reason text can say that the hostname has no region.
* **A large request to a service other than S3 with no content hash.** When a request has no `x-amz-content-sha256` header, Agent Proxy hashes the body before signing and refuses a body over 1 MB (1,048,576 bytes). The AWS CLI and SDKs add that header for S3 but usually not for other services.
* **An S3 upload with signed chunks.** Agent Proxy signs the uploads the AWS CLI and SDKs send by default, including an upload sent in chunks with a checksum trailer. It can't sign an upload whose chunks the client signs one by one, which the CLI and SDKs do only when payload signing is turned on for the profile. The reason text reads `chunked signing (<mode>) is not supported through the proxy`.

**How to resolve**

| Cause | Do this |
| :- | :- |
| Hostname with no usable region | Use the service's regional endpoint, `service.region.amazonaws.com` (for S3, also `bucket.s3.region.amazonaws.com`), and make sure that host is in the connection's **Allowed hosts**. A host that exists only with the region before the service name, such as an OpenSearch domain endpoint, can't be reached through a federated connection. [Contact Anthropic](#contact-anthropic) with the hostname. |
| Public AWS page | In the connection's [**Edit connection** dialog](/docs/claude-tag/admins/federated-access/overview#manage-federated-connections-on-the-connectors-tab), narrow **Allowed hosts** to the service hosts Claude needs. If Claude then says that the page's host isn't allowed, [add it as an allowed domain](/docs/claude-tag/admins/add-connections#add-a-domain). |
| Large request to a service other than S3 | Keep the body under 1 MB, or have Claude send the request with an `x-amz-content-sha256` header set to the hex SHA-256 of the body, for example with `curl`. For large data, upload to S3 and pass a reference instead. |
| S3 upload with signed chunks | Have Claude remove `payload_signing_enabled = true` from the profile in `~/.aws/config`, or add `request_checksum_calculation = WHEN_REQUIRED` to that profile as the reason text suggests, then retry. Either change makes the client send the upload in a form Agent Proxy signs. If the upload still fails, [contact Anthropic](#contact-anthropic). |

### The cloud API answers 403 after a successful exchange

**What you see**

Claude reports a 403 from an AWS or Google API, with the provider's own error body rather than a reason beginning "request blocked".

**What it means**

The token exchange worked and Claude called the API with the exchanged credential, but the API refused the call for a reason such as one of these:

* **A missing permission.** The role or identity lacks permission for that action.
* **A Google API that needs an OAuth scope of its own.** For Google Cloud, the exchange always requests the `https://www.googleapis.com/auth/cloud-platform` scope, and there's no setting to change it. Google Cloud APIs accept that scope, and IAM decides what the credential can do on those APIs. APIs that need an OAuth scope of their own, such as the Google Drive, Calendar, and Gmail APIs, answer 403 for insufficient scopes whatever IAM allows.
* **A VPC Service Controls perimeter.** Google's error says `Request is prohibited by organization's policy`.

If the 403 comes from a Google Cloud API, such as Cloud Storage, the OAuth scope isn't the cause, so check the permission or the perimeter. If the 403 comes from an API that needs an OAuth scope of its own, such as the Google Drive, Calendar, or Gmail API, the cause is the OAuth scope.

**How to resolve**

* **A missing permission.** Grant the IAM permission to the AWS role, the Google Cloud service account, or the federated identity when no service account is named. Then ask Claude to try again. For AWS, the new permission applies without a new sign-in.
* **A Google API that needs an OAuth scope of its own.** A federated connection can't reach that API. To connect Google Drive, Calendar, or Gmail another way, see [Choose OAuth or a service account](/docs/claude-tag/admins/connections/google#choose-oauth-or-a-service-account). If a channel gets both that connection and the federated connection, keep the two from covering the same host; see [Which credential wins](/docs/claude-tag/admins/attach-to-scope#which-credential-wins).
* **A VPC Service Controls perimeter.** [Add an ingress rule](/docs/claude-tag/admins/federated-access/gcp#allow-the-connection-through-a-vpc-service-controls-perimeter) for the API.

If the role or identity already has the permission, check for these causes:

* **Revoked AWS sessions.** After you revoke a role's sessions, AWS denies requests until Claude signs in again. Claude does that within about five minutes if AWS keeps answering requests with 403.
* **Another AWS policy.** Check whether a bucket policy, permissions boundary, or service control policy denies the action.
* **No token.** Check whether [Claude's requests arrive with no token](#requests-from-claude-arrive-with-no-token).

### upstream request failed

**What you see**

Claude's request to your gateway or API got HTTP 502 with the reason `upstream request failed`.

**What it means**

Claude got no answer from the host it called. Either it couldn't connect, or the connection closed or timed out before a valid response arrived.

**How to resolve**

Check each of these for the gateway or API:

* Its host name resolves in public DNS to a public IP address
* Its TLS certificate hasn't expired, matches the host name, and comes from a public certificate authority
* It's running and [accepts traffic from Anthropic](/docs/claude-tag/admins/network-requirements)

The request might have arrived even though Claude got no answer. If the request changes data, check your logs before you ask Claude to retry.

## Rejections in your own logs

### Requests from Claude arrive with no token

**What you see**

Your gateway or API gets requests from Claude with no token, or AWS or Google Cloud refuses them because they carry no valid credentials. Other kinds of request to the same host can still work, for example `POST` when `GET` fails.

**What it means**

An [allowed domain](/docs/claude-tag/admins/add-connections#add-a-domain) also covers the host, including through a wildcard or a `*` entry. A domain entry attaches no credential, and Agent Proxy uses it instead of the federated connection for the requests it allows when either of these is true:

* **Narrower scope**: the domain entry applies at a narrower [scope](/docs/claude-tag/concepts/glossary#scope) than the connection, such as the channel when the connection applies to the workspace
* **Same scope, added first**: both apply at the same scope, and the domain entry was added before the connection

A bundle that reaches the channel through a [channel rule](/docs/claude-tag/admins/attach-to-scope#attach-a-bundle-to-channels-by-name) counts as applied at the channel.

A request also goes out with no token when the connection doesn't cover it and the channel's [environment](/docs/claude-tag/concepts/glossary#environment) allows the host.

**How to resolve**

Remove the domain entry, or change it so that it no longer covers the connection's hosts. The connection allows the requests it covers without a domain entry. If no domain entry covers the host, check the connection's **Allowed hosts**, **Methods**, and **Path prefixes**.

To keep an entry that covers other hosts too, such as `*`, apply the connection's bundle at the entry's scope or a narrower one. Then remove the entry and add it again with the same settings, so that the connection is the older of the two.

### Your gateway rejects every token

**What you see**

Every request from Claude gets 401 or 403 from your gateway, including the connection check's token for the **Control subject**.

**What it means**

One of the standard checks is configured with the wrong value. Your gateway's log of the failing check is the fastest route; if it logs nothing, work down the list. The values to compare against are shown in the **Connect a gateway** dialog before you enter an address, as described on [Connect a gateway](/docs/claude-tag/admins/federated-access/connect-a-gateway#copy-the-values-and-deploy-the-gateway).

**How to resolve**

| Check | What to confirm |
| :- | :- |
| Audience | The `aud` claim is a JSON array with one element, your gateway address exactly as the console stored it: `https://` plus the lowercase host, no path or trailing slash. Use your library's audience option rather than comparing the raw claim to a string. |
| Issuer | Exactly `https://identity.anthropic.com/agents`, including the path. A verifier configured with any other issuer value, such as the bare host, a different path, or a trailing slash, rejects every token, including the connection check's token. |
| Signing keys | Fetched from the JSON Web Key Set (JWKS) named in `https://identity.anthropic.com/agents/.well-known/openid-configuration`. Accept ES256 only. Select the key by `kid`, and refetch the JWKS on an unknown `kid` before rejecting. |
| Time | The token expires 10 minutes after issue (`exp`) and is valid from 15 seconds before issue (`nbf`). Check `exp`, allowing up to 60 seconds of clock skew, and make sure your gateway's clock is right. |
| Subject | The subject check accepts your listed agents' full subjects and the **Control subject**, or at minimum every subject starting with your **Subject prefix**, `wimse://identity.anthropic.com/org/<your organization ID>/agent/`, including the `/agent/`. A list that omits the **Control subject** fails the connection check, and a list that omits an agent rejects that agent's requests. |

### Your gateway sees the same token ID on many requests

**What you see**

Requests within a few minutes of each other carry a token with the same `jti`. A gateway that treats a repeated `jti` as a replay rejects almost everything.

**What it means**

This is normal. Claude reuses a token for a session's requests to the same gateway for about five minutes, or until your gateway answers 401 to it. A plain 403 from your gateway doesn't refresh the token. A busy session can use many tokens at the same time, so you also see new token IDs within those minutes. Exchanges are different: Google Cloud and an authorization server each see a token once per exchange.

**How to resolve**

Don't do per-request replay detection at a gateway. Rely on the signature, audience, expiry, and subject checks.

### Your gateway, trust policy, or IAM binding pins a full agent subject

**What you see**

One of two things. The connection check passed, but Claude's requests from a channel get 403 from your gateway. Or a gateway mapping, AWS trust policy condition, Google Cloud IAM binding, or VPC Service Controls rule that matched a full subject ending in `/agent/cagt_...` stopped matching. That can happen after the Slack channel is deleted and recreated, or after it's shared with another workspace in your Enterprise Grid or stops being shared.

**What it means**

Your rule accepts only specific agents. The connection check's **Control subject** is a reserved agent, so a rule listing it passes the check while rejecting real agents. And an agent ID can change: deleting and recreating a channel creates a new agent, so a pinned subject no longer matches that channel's tokens. A channel's agent ID can also change when it's [shared with another workspace in your Enterprise Grid](/docs/claude-tag/admins/federated-access/token-reference#subject) or stops being shared. A pinned subject can then stop matching that channel's tokens. By default the sample gateway accepts only the subjects listed in its configuration, and it logs the verified subject of each agent it rejects.

**How to resolve**

If you pin exact subjects, keep the list current. [Copy the channel's subject from its **Advanced** tab](/docs/claude-tag/admins/federated-access/token-reference#find-the-subject-for-a-channel). If the tab doesn't show one, or your rule already lists it, log the verified subject of each rejected request. A logged subject can belong to [an agent that several channels share](/docs/claude-tag/admins/federated-access/token-reference#find-the-subject-for-a-channel). Before you add a new agent's full subject to your rule, check that it starts with your **Subject prefix**, `wimse://identity.anthropic.com/org/<your organization ID>/agent/`. Don't add a subject that fails this check, and remove any listed subject that fails it.

For a gateway, also add the **Control subject** with no access. Update the rule whenever a channel's agent ID changes, for example when the channel is deleted and recreated or its sharing changes. If keeping the list current isn't practical, accept every subject that starts with your **Subject prefix** instead, which is the minimum form of the subject check. In the sample gateway, that is an `organization_principals` entry in `config.yaml`.

### AWS refuses AssumeRoleWithWebIdentity

**What you see**

Claude reports `injection failed` with HTTP 502, and CloudTrail shows an `AssumeRoleWithWebIdentity` event for the role with an error code. If the reason says that the sign-in was refused and you find no event, check the settings for both `InvalidIdentityToken` and `AccessDenied`.

**What it means**

STS refused to issue credentials for Claude's token. The trust relationship between your role and Anthropic's issuer isn't right.

**How to resolve**

| CloudTrail error | What to confirm |
| :- | :- |
| `InvalidIdentityToken` | The IAM OIDC identity provider's URL is exactly `https://identity.anthropic.com/agents`, with the `/agents` path (AWS displays it without `https://`), and its audience list includes `sts.amazonaws.com`. |
| `AccessDenied` | The trust policy's condition keys start with `identity.anthropic.com/agents:`; the `aud` condition is `StringEquals` on `sts.amazonaws.com`; the `sub` condition matches the token's subject, either `StringEquals` on this agent's full subject or `StringLike` on `wimse://identity.anthropic.com/org/<your organization ID>/agent/*`. Before you add a full subject to the condition, check that it starts with your **Subject prefix**. `AccessDenied` also appears when the role was deleted or renamed. |
| Any other code | AWS's STS documentation describes it. If the two rows above check out, the token itself is fine. |

AWS credentials are reused for up to an hour for the same agent, so several threads' requests can appear under one CloudTrail session. A trust policy change doesn't affect credentials that Claude already has. Claude signs in again when they're about to expire, or within about five minutes if AWS keeps answering requests with 403.

### Google Cloud refuses the token exchange

**What you see**

Claude reports `injection failed` with HTTP 502. Google's token exchange rejected the token, or the service account impersonation that follows it was refused. The message doesn't say which check failed.

**What it means**

The workload identity pool's provider or attribute condition doesn't accept the token, the federated identity can't act as the service account you named, or a VPC Service Controls perimeter refused the request.

**How to resolve**

Google can record the reason in your Cloud Audit Logs. The Security Token Service API entry covers the token exchange, and, if you named a service account, the IAM Service Account Credentials API entry covers the impersonation. Both are Data Access audit logs, which Google keeps off by default, as described under [Verify the connection](/docs/claude-tag/admins/federated-access/gcp#verify-the-connection).

If a VPC Service Controls perimeter refused the request, the refusal is in the Policy Denied audit log of the project that holds the pool or the service account. To fix it, [add an ingress rule](/docs/claude-tag/admins/federated-access/gcp#allow-the-connection-through-a-vpc-service-controls-perimeter).

Google [doesn't log every refused exchange](https://docs.cloud.google.com/iam/docs/audit-logging/examples-workload-identity), so a missing entry doesn't mean that the token wasn't issued. If the logs don't show the reason, work through the checks in order. If every check passes, [contact Anthropic](#contact-anthropic).

| Check | What to confirm |
| :- | :- |
| Attribute condition | The provider's attribute condition accepts this token. A condition that lists full subjects must include this agent's subject. Before you add a full subject to the condition, check that it starts with your **Subject prefix**. A condition on your **Subject prefix**, `assertion.sub.startsWith("wimse://identity.anthropic.com/org/<your organization ID>/agent/")`, accepts every agent in your organization, as does `attribute.org == "<your organization ID>"` if you mapped `attribute.org` from `assertion.tenant`. Comparing the subject to the prefix with `==`, as in `assertion.sub == "wimse://identity.anthropic.com/org/<your organization ID>/agent/"`, never matches, because every subject continues past the prefix with an agent's ID. Use `startsWith` on the prefix, or `==` on a full subject. |
| Issuer, attribute mapping, and audience | The provider's issuer is `https://identity.anthropic.com/agents`, its attribute mapping sets `google.subject` to `assertion.sub` (and `attribute.org` to `assertion.tenant` if your condition or grants use it), and the **Workload identity provider** you entered in the console is the provider's full resource name, which is the token's audience. |
| Service account grant | If you named a service account, the federated identity holds a role on it that allows `iam.serviceAccounts.getAccessToken`, such as `roles/iam.workloadIdentityUser`. |

### Your authorization server rejects the grant

**What you see**

Claude reports `injection failed` with HTTP 502, and your authorization server's log shows a `POST` to the token endpoint answered with a 4xx, typically `{"error":"invalid_grant"}`.

**What it means**

Your server didn't accept Claude's identity token as a JWT bearer assertion.

**How to resolve**

| Check | What to confirm |
| :- | :- |
| Grant shape | The token endpoint accepts `grant_type=urn:ietf:params:oauth:grant-type:jwt-bearer` with the token in `assertion`, plus `resource` and `scope` if you set them, as a form-encoded `POST` with `Accept: application/json`. No `client_id` or client secret is sent, so the endpoint must accept the grant without client authentication. |
| Audience | The token's `aud` is your authorization server's issuer identifier exactly as you entered it when connecting the server, or the token endpoint URL exactly as registered if you left the issuer identifier empty, as a one-element array. The **Audience** row of the **Connect an authorization server** dialog shows the value. |
| Issuer and keys | As for a gateway: issuer `https://identity.anthropic.com/agents`, keys from its discovery document, ES256 only. |
| Token type | Your server must accept both `oauth-wag+jwt` and `JWT` as the token's `typ` header. Some libraries reject `oauth-wag+jwt` unless you configure them to allow it. |
| Subject | Your server must accept only your own agents' full subjects, or at minimum require the **Subject prefix** shown in the **Connect an authorization server** dialog (or pin `iss` and `tenant`, which is the same check). The console's connection check doesn't run for token endpoints, so nothing tests this check for you. |
| Response | A JSON body with `access_token`, `expires_in`, and, if `token_type` is present, the value `Bearer`. An `expires_in` under 5 minutes or over 1 day, or a missing one, makes Claude exchange a fresh token on every request, which shows in your log as one grant per request. |

Claude doesn't read `error_description`, so put the detail in your server's log rather than in the response.

## Contact Anthropic

If no entry resolves the problem, contact your Anthropic account team and include:

* Your organization name and the channel where it happened
* The time of the failing request, with the time zone
* The error text Claude reported, including the HTTP status and the connection's name where the error shows one
* For a gateway, the line from your gateway's log; for AWS, the CloudTrail event; for Google Cloud, the audit log entry; for an authorization server, the request and response your server logged

Never send a token itself. Anthropic's logs record why a token was refused or not issued, and the time and connection name are enough to find the entry.

## Related resources

* [Federated agent access overview](/docs/claude-tag/admins/federated-access/overview): how the token works and which connection type to use
* [Connect a gateway](/docs/claude-tag/admins/federated-access/connect-a-gateway): the setup steps and the connection check in full
* [Identity token reference](/docs/claude-tag/admins/federated-access/token-reference): every claim, the lifetime, and key rotation
* [Limits](/docs/claude-tag/admins/federated-access/limits): counts, lengths, and lifetimes
* [Troubleshoot Claude Tag setup](/docs/claude-tag/admins/troubleshooting): errors outside federated agent access